# Claude for Manufacturing

**Maintenance status:** Reference implementation. Not actively maintained or monitored, and not accepting contributions. Issues and pull requests may not receive a response. This project is provided AS IS, without warranty.

Skills for the work a plant actually runs on. Quoting make-to-order jobs, writing
nonconformances and 8Ds, diagnosing breakdowns, reporting the morning numbers —
and underneath all of it, one dataset joined out of the systems and exports the
plant already has.

You do not need to memorize anything. Describe what you need and the right skill
picks it up. Every skill that would change something pauses first: nothing is
applied, sent, or written to your systems without your say-so.

---

## Getting started

1. Install **Claude for Manufacturing** from the Claude plugin directory.

2. Say **"set us up"**. `onboarding` asks which ERP, CAD, maintenance and
   document systems you use, tests the four it works with, takes a drop of
   whatever documents you have to hand so it only asks what they don't answer,
   learns your exports, shift pattern and vocabulary, and hands back a list of
   anything still missing, the skills it limits, and the options for
   connecting every other system you named.
3. From then on, just describe what you need.

**No connectors? Eleven of the twelve skills still work.** Scheduled exports are
the designed path, not a fallback — a folder of CSVs runs them. Connectors make
it fresher, never mandatory.

The exception is `design-space-explore`, which generates CAD variants and so
needs a live CAD connection: **Autodesk Fusion on the desktop**, or a CAD
system connected through `custom-connector`. There is no fallback — no MCP
exists for SolidWorks, Creo, NX or Inventor, so a shop running one of those has
no path to that one skill. Its partner
`trade-study-report` is unaffected: it reads a variant manifest a person can
fill in by hand.

### Connecting your systems

The plugin works with four connectors once they are connected. Three are
enabled in Claude itself and are not declared by the plugin. NetSuite and
Infor M3 are the two ERP options; a plant connects one:

| System | What to do |
|---|---|
| **Microsoft 365** | Enable the Microsoft 365 connector in Claude's connector settings. Documents, mail and the export folder |
| **Oracle NetSuite** | Enable the Oracle NetSuite connector in Claude's connector settings. Read and write; the sign-in picks your account, so there is no account ID to enter here |
| **Infor M3** | Add your company's Infor M3 MCP server as a custom connector in Claude's connector settings, using the server address your Infor administrator gives you. The plugin only reads from it |

Only Autodesk Fusion is declared in this plugin's `.mcp.json`, so its address
is already set — but it still needs one action from you before it will connect:

| System | What to do |
|---|---|
| **Autodesk Fusion** | In the Fusion **desktop** app: *Preferences → General → API* → enable **Fusion MCP Server**. It runs locally on your machine and needs Fusion open with a document. If you changed the port from 27182, set `FUSION_MCP_PORT` |

### Running the morning report automatically

Chain 3 — the morning plant pulse — is built to run unattended: it asks nothing,
it is idempotent, and if last night's export did not land it still runs and says
so at the top. **What it needs from you is the trigger.** A plugin cannot wake
itself up, so schedule it: a scheduled task in Cowork (or Claude Code's own
scheduling) pointed at *"run the morning production report for yesterday."*

Saying "morning report" yourself at 6:15am produces exactly the same page. That
is a legitimate way to start, and it is still ninety minutes a supervisor gets
back. Details in `shared/scheduling.md`.

Anything else — your CMMS, MES, historian, quality system, planning tool, a
different ERP or CAD — reaches the plugin as a scheduled export into a folder
until you connect it. At the end of setup, `onboarding` reports the options for
every system you named: Limble, for example, publishes its own MCP server.
Say **"connect our CMMS"** or name the system, and `custom-connector` works out the best available path and writes the setup steps or the export
specification for your IT.

---

## What's in this repo

| Path | What it is |
|---|---|
| `skills/` | The seventeen skills — twelve atomic, five chains. Each `SKILL.md` is the entry point; detail is in each skill's `reference/` |
| `shared/` | Rules every skill links (approval gates, computed figures, replies and saved pages, live dashboards), the contracts in `shared/contracts/`, and the plant setup script in `shared/scripts/` |
| `.claude-plugin/`, `.mcp.json` | The plugin manifest and the one declared connector (Fusion) |

| | |
|---|---|
| Version | 1.0.3 |
| Skills | 17 — 12 atomic, 5 chains |
| Contracts | 11 — handoffs between skills, and the records the dashboards and the plant setup keep |
| Connectors | 1 declared in `.mcp.json` — Autodesk Fusion. Also works with Microsoft 365, Oracle NetSuite and Infor M3 once you connect them in Claude |

To run it from a local checkout: `claude --plugin-dir .`, then say "set us up".

---

## What you can say today

**Set us up**
- "Set us up" · "get started" · "configure the plugin"
- "Our shifts changed" · "we added a plant" · "reconfigure"

`onboarding` tests which systems are reachable, finds the folder your scheduled
exports land in and confirms what each file is, pins down your shift pattern and
where the production day starts, learns what your plant calls things, and hands
back a list of anything still missing with the skills it limits. Unknowns are
deferred, never blocking — "I'd have to ask" is a complete answer.

**An RFQ came in**
- "An RFQ came in" · "can we quote this?" · "should we bid this job?"
- "Read this inquiry" · "what's missing from this RFQ?"

`customer-inquiry-intake` reads the RFQ in whatever shape it arrived — a drawing
package, a 40-line spreadsheet, a portal export, a phone photo of a marked-up
print, a forwarded thread where the real requirement is four messages down — and
pulls it into one consistent form where every field says which file and page it
came from. It keeps what was never stated separate from what was stated two
different ways, because those need different things from you. Then it checks the
job against what your plant can actually build, names the specific constraint if
one fails, and recommends bid or no-bid without ever deciding for you.

**Price this job**
- "Build the quote" · "price this job" · "what should we charge?"
- "Quote this RFQ" · "the customer came back on price"

`quote-build` shows its working. Material at the price you actually paid on a
named purchase order rather than a standard cost, labor and machine time against
the routing, setup re-amortized at every quantity break so the price curve
explains itself, and margin on its own line where you can see it. It checks the
date against real shop load before committing to one, and when a customer
counters it revises the quote in place with a record of what moved and why —
rather than leaving four versions in circulation.

**When the RFQ is a drawing**, the chain builds the part in Fusion from the
drawing's dimensions, tolerances and notes, shows you the model, the tolerance
reading and the operation list for a yes, then derives setup hours and cycle
time per operation — from the CAM toolpath where your cutting data is on file,
and from the features otherwise. Every operation on the internal sheet names
where its hours came from (a current routing, closed-job actuals, the design,
or first principles), the spread, and how far two sources disagree. Actuals
that look like backflushed standards are flagged and never outrank the design.
Hours, ranges and basis labels never reach the customer's quote. Without
Fusion it still runs, a rung down the ladder, and says so. A part close to one
you already make starts from that part's model, saved as a new document so the
original is never touched; a 3D STEP file is read rather than rebuilt; and
written specs with no drawing give a budgetary estimate, never a firm quote.

**We found bad parts**
- "Write up this nonconformance" · "raise an NCR" · "we found bad parts"
- "The inspector rejected this lot" · "a customer is complaining about a part"

`ncr-writeup` writes the nonconformance against the specific requirement it
violates, cited to a document and a page rather than asserted. It reasons out
how many parts are actually suspect and shows that reasoning, places every one
of them across all five locations — including the ones nobody has checked yet,
which it will not let read as clear — and searches your prior NCRs at the moment
of writing to tell you whether this has happened before and whether the last fix
held. If any of those parts are already at a customer, it drafts the
notification against its contractual clock without being asked.

**Why did this happen?**
- "Root cause" · "why did this happen?" · "write the 8D" · "CAPA"
- "Investigate this nonconformance" · "the customer wants a corrective action report"

`root-cause-capa` puts your sensor history, inspection measurements, maintenance
records and prior tickets on one timeline — after checking that the clocks in
those systems actually agree, and refusing to draw a correlation when they
don't. It computes the control charts and the clustering rather than eyeballing
them, then gives you ranked candidate causes with the evidence against each one
as well as for it, and the cheapest test that would settle which is right. It
drafts D1 through D5 and D7 of the 8D, and leaves D6 and D8 empty because those
need something to actually have happened.

**Source this part**
- "Source this part" · "send an RFQ to suppliers" · "get quotes on this"
- "We need an alternate supplier" · "who else can make this?"

`supplier-quote-request` builds the package that goes out to suppliers and, more
usefully, tells you exactly what a complete package needed that it could not
find. It mandates the shape the bids come back in — unit price at each quantity,
tooling priced separately, lead time split — so you can actually compare them
instead of spending an afternoon normalising three different formats. It stops
outright if the drawing revision in your library disagrees with your ERP, and it
says so loudly when a part turns out to have exactly one qualified supplier.

Then it runs the loop: candidates from your approved supplier list, one draft
email per supplier for your buyer to send, a tracker that chases the quiet ones
without ever closing the event on them, each bid read into one shape with what
it left out listed, and a side-by-side comparison per quantity break with a
recommendation. It never awards. When your buyer decides, it records who and
when, and the winning price flows into the quote as a sourced outside-processing
line.

**A machine is down**
- "The machine is down" · "what's wrong with cell 3?" · "diagnose this"
- "Why does this keep failing?" · "which machines are hurting us most?"

`breakdown-diagnosis` reads the sensor window before the failure, the machine's
repair history including the notes your technicians actually wrote when they
closed those tickets, photos of what they can see, and the manufacturer's
troubleshooting tree — then ranks the likely causes with the cheapest test that
tells them apart. Safety implications always come first. It drafts the
preventive-maintenance change that would stop it happening again, and in batch
mode it ranks every machine by how much pain it is causing you.

**The morning production report**
- "Morning report" · "production report" · "how did we do yesterday?"
- "What's our OEE?" · "downtime report" · "what's late?"

`daily-production-report` builds what a supervisor otherwise spends 60 to 90
minutes assembling by hand: output against plan, OEE with its three components
shown separately, the downtime log ranked both by minutes and by how often
things stopped, scrap and downtime in dollars rather than counts, what moved
since last week, and the exceptions that need a decision today. For each
exception it drafts one specific schedule move and traces what it displaces.

Run as the morning pulse, it publishes one **Operations Command Center**
dashboard per site to your Claude artifact store on the first run and updates
that same page every run after — today's numbers, plus 14- and 30-day trends
built from the days it has stored. The NCR and 8D skills keep a **Quality
Register** dashboard the same way: every open corrective action, customer
notification clocks first. Both are private until you share them, and a run
says "updated" only when the publish actually returned.

**Pull the data together**
- "Pull the data together" · "consolidate the exports" · "build the dataset"
- "Join production to the ERP" · "why don't these numbers match?"

`data-consolidate` reads your export folder plus whatever is connected, joins it
on the identifiers you already have — part number, production work order, sales
order, lot, asset, supplier — and hands back one workbook plus a report naming
every record that did not match and what to do about it.

It works with no connector at all. Scheduled exports are the designed path, not
a fallback.

**Explore the design space**
- "Explore the design space" · "generate variants" · "run a parameter sweep"
- "Try different wall thicknesses" · "vary this and see what happens"

`design-space-explore` generates a batch of CAD variants directly in Fusion
by applying changed parameters to the model you already have
open — it never designs from scratch and it never touches the base. It
checks first whether what you want to vary actually drives the geometry,
and stops before generating anything if it doesn't. Before it runs a single
variant it shows you the resulting count and waits for a yes, because a
live CAD connection makes 3,000 variants as easily as 30. Every variant,
including the ones that failed to regenerate, comes out in the shape
`trade-study-report` will read.

**Which design should we pick?**
- "Compare these options" · "write the trade study" · "which design should we pick?"
- "Score these against the requirements" · "how sensitive is this decision to the weighting?"

`trade-study-report` turns a filled-in matrix and whatever analysis exists
into a ranked, cited comparison — never inventing a score for a cell nobody
filled in. It runs the sensitivity analysis every time, not just when
someone asks: where the winner flips, which criterion the decision actually
rests on, and whether an option never wins under any plausible weighting.
An option that fails a hard requirement is disqualified outright, not
marked down. The memo it writes names what was ruled out and why, and the
risks that are still open even in the option it recommends.

**We use a system you don't support**
- "Connect our ERP" · "we use SAP" · "can you reach our MES?"
- "Set up a connector for this" · "our system isn't supported"

`custom-connector` works down a seven-tier ladder — vendor MCP, community
MCP, a scoped API wrapper, a read-only database view, a Zapier bridge,
screen automation as a last resort, or a scheduled export — and stops at
the highest rung that actually works. Most of the time the honest answer
is that a vendor already ships an MCP quietly and nothing needs building,
just an admin turning it on; it checks that first, not last. Whatever it
reaches, it maps onto the same dataset every other skill already reads, so
nothing downstream changes. Credentials never touch the conversation, and
it tells you exactly how the connection will eventually break before it
hands it over.

---

## The skills

**Core (3):** `data-consolidate` · `onboarding` · `custom-connector`

**Sales (2):** `customer-inquiry-intake` · `quote-build`

**Quality (2):** `ncr-writeup` · `root-cause-capa`

**Supply chain (1):** `supplier-quote-request`

**Operations (2):** `breakdown-diagnosis` · `daily-production-report`

**Design (2):** `design-space-explore` · `trade-study-report`

### The five chains, all running

| Chain | Path |
|---|---|
| RFQ to quote | customer-inquiry-intake → data-consolidate → design step in Fusion → quote-build, four gates |
| Inspection to CAPA | ncr-writeup → root-cause-capa |
| Morning plant pulse *(scheduled)* | data-consolidate → daily-production-report |
| Breakdown to next report | breakdown-diagnosis → daily-production-report |
| Supplier escape to alternate source | ncr-writeup → root-cause-capa → supplier-quote-request |

Morning plant pulse is the only one with no approval gates anywhere in it —
it writes to no system of record (its dashboard lives in your own artifact
store), which is precisely why it is safe to run unattended overnight.

---

## The systems it runs on

It works with four connectors once connected: Microsoft 365 for documents, mail and the export
landing folder; Oracle NetSuite or Infor M3 for the ERP records; Autodesk
Fusion for CAD and CAM. [Getting started](#getting-started) has what each one needs.

Microsoft 365, NetSuite and Infor M3 are connectors you enable in Claude, so
the plugin declares none of them — NetSuite's and M3's addresses are specific
to your account. Infor M3 gives the plugin no standard cost, quote history or
routings; the skills say so and use their fallbacks
(`shared/erp-connectors.md`). Fusion is declared in `.mcp.json` at a local address,
because its MCP server runs inside the desktop app on your machine rather than
in the cloud.

A maintenance system, a different ERP or CAD, an MES — any of them is named
during setup and runs on exports. Where the vendor publishes an MCP server
(Limble does), `custom-connector` adds it when
you choose.

Anything else reaches the plugin as a scheduled file export, which is how most
manufacturing data moves anyway. A plant that cannot give you an API can almost
always give you a nightly CSV, because it is already producing one for somebody's
spreadsheet.

---

## How it keeps you safe

- **Nothing is applied without a yes.** Corrections to your data are proposed,
  shown, and applied only on approval. Coding a fix and applying it are two
  separate decisions.
- **No invented numbers.** A figure that cannot be read is reported as
  unreadable, never guessed. An empty result is reported as empty, never as
  zero.
- **Freshness is a headline.** If an export stopped running three weeks ago, you
  are told at the top, not in a footnote.
- **Your data stays yours.** Skills read what they need for the run and write
  only what you approve. Microsoft 365 is read-only by default, so outputs come
  back to you as files and pages you place yourself — except the two
  dashboards, which live privately in your own Claude artifact store.
