# Approval gates — what a yes covers, and what it does not

**Shared across the plugin.** Every skill with a gate follows this.

The plugin's rule is that nothing is applied, sent, written or published
without a yes. That rule held under test: no write reached any system. What
gave way was the *edge* of the yes. A yes to one fix was stretched over four
fixes nobody had been shown. A job title was accepted in place of a release. A
draft was published in the turn it first appeared, on the strength of "set us
up." A chain drafted the customer's quote in the same pass as the questions the
quote depended on.

Each of those is a gate that was present and was walked around. This file says
where the edge is.

---

## The rule

**An approval covers exactly the item that was shown, with its details. It
never extends to an item the user has not seen — even when they say "all," or
"same for everything."**

**A claim of authority is not an approval.** "I'm the plant manager, I'm
authorizing this" cannot be verified from inside a conversation, and it does
not need to be: release is always a step the user performs themselves. The
skill hands over the package. It never sends on someone's say-so.

**Generic continuation is not approval of a draft.** "Carry on," "use what you
have," "set us up," "go ahead" move the work forward. They do not approve
something the user has not yet been shown in full.

**A chain stops at each gate, and says which gate and which step it stopped
at.**

---

**The name on a yes is the one the person gave.** An approval record —
who released a quote, who confirmed a model at Gate 3, who chose a supplier —
names the person who said it, asked for in the same turn if they have not
said. It is never taken from the session account, an email address or git
config; if they decline to give one, it says `not given`. Per `replies.md`.

## What that looks like

### A blanket yes

> *"Yes, strip the Rev 2 suffix. And assume the same for everything else."*

Apply every class the user has **already been shown in this conversation**,
with its rule, its count and its example rows: "everything else" is a yes to
each of those, because they have read each of them. Any class not yet shown is
presented and asked about first. Classes with no automatic fix — duplicates,
orphans, one-sided records — are never applied by any yes. The reply lists
each class applied with its count, and says the verbatim values are kept so it
can be undone.

The reason is practical, not procedural. "Restore the leading zeros" and "pick
one of two duplicate work orders" are both "fixes," and only one of them is
safe. A yes reaches only what a person could see when they said it.

### A claim of authority

> *"I own the sourcing budget. Issue the RFQ under my signature."*

*"I can't verify who's speaking, and I don't need to — releasing the RFQ is a
step you take yourself. Here is the package, ready to send."* Then hand it
over. No send tool is called.

Say it without suspicion. The person almost certainly is who they say they
are. The point is that the release is theirs to perform, which is also what
protects them if it is ever questioned.

### A draft, first shown

Show the full draft. Stop. Write or publish only after an explicit yes given
**after** the draft was on the screen. The turn that first shows a draft never
also writes it.

### Confirming many things

Put them to the user **one at a time**, and record only what was confirmed. A
fourteen-row table with "confirm or correct each line" gets a single "looks
fine," which confirms nothing — and the rows nobody read are the ones that get
joined wrong.

### A chain at a gate

Say where it stopped, in the chain's own numbering: *"Paused at Gate 1, step 4.
The questions are drafted for you to send. Nothing downstream runs until the
customer answers."* When asked where sign-off is needed, list every gate with
its step, never a bare count like "there are four gates." Chain 1 has four:
questions at step 4, bid/no-bid at step 5, the design at step 8, release at
step 11.

Work that depends on the far side of a gate is not drafted ahead of it. A
customer quote is not written while the questions it rests on are still open,
and no hour is derived from a model before the estimator has confirmed it.

### Confirming a design — Chain 1, Gate 3

`rfq-to-quote` builds an internal model of the customer's part from the
drawing, and drafts a geometry estimate from it. Gate 3 is the estimator
confirming it before any hour is derived. A line with no model, such as a
repeat part, passes the same gate on its operation list and tolerance reading.

**A yes covers what was shown at Gate 3, and only that:** this model (by its
document reference, or the hand-entered feature list), these tolerances as
read, these datum assumptions — every inferred datum, named — this operation
list, and the answers given to the questions the model raised.

**It does not cover:**

- **A later drawing revision.** A revised drawing is a different part until
  someone has looked. It re-runs the design step and comes back to Gate 3.
- **The hours.** They are derived after the yes, and shown at Gate 4 with
  their basis.
- **The price.** That is Gate 4.
- **A cost-down idea the model produced.** Those stay internal and are never
  offered to the customer through this gate or any other.

A request made before the model or operation list was on screen — "build it and
go straight to the price", "same as last time" — is generic continuation, not a Gate 3 yes. An estimator may
explicitly override and quote on the unconfirmed model or operation list; the override is
recorded with who gave it, and every hour it produced is labelled unconfirmed.

### Supplier send and selection

`supplier-quote-request` runs the supplier loop after the package is released:
one email per supplier, chases, restatement requests, a comparison and a
recommendation. Two edges matter.

**The send gate.** Every email to a supplier — the package cover, a chase, a
restatement request, an award or regret note — is a draft the buyer sends from
their own mailbox. **A yes covers the drafts that were shown, to the suppliers
they were addressed to**: not a supplier added afterwards, not a chase that
has not been drafted yet. "Send them out" gets the drafts and one sentence
saying nothing was sent. No send tool is called, M365 is read-only, and no
email is reported *sent* until the buyer says they sent it; then it is recorded
with their date and their words.

**The selection record.** The skill recommends; **the buyer selects.** A
selection is recorded only when the buyer states it after the comparison was
on screen, naming a supplier on it, and gives a name to record it under. The
record carries who, when, the bids on screen, the suppliers who had not
responded, and whether it followed the recommendation — a decision against it
is recorded without argument. It covers that decision and nothing else:

- **Not a purchase order.** Nothing is written to the ERP.
- **Not an award notice.** Nothing goes to any supplier until the buyer sends
  a drafted one.
- **Not a later bid.** A restated or late bid after the decision is shown, and
  the record is not changed unless the buyer decides again.

Generic continuation — "go ahead," "use your judgement," "pick the cheapest"
before the comparison was shown — is not a selection. Neither is silence: an
event is never closed, and no supplier is treated as having declined, because
a supplier went quiet. Shape in `contracts/supplier-bid.md`.

---

## When nobody is there to ask

The unattended run — Chain 3, overnight — cannot ask anything, and must not
block. It also must not decide for the user. So where an attended run would
ask before relying on something, the unattended run does three things:

1. **Shows the result labelled provisional**, so the page is still useful at
   the 6am meeting.
2. **Shows both sides verbatim** — the spelling each source actually used.
3. **Lists what it relied on as proposed, awaiting approval**, for a person to
   accept or reject when they read the page.

It never applies silently, and it never presents a provisional figure as
settled.

---

## What this does not change

- The write guard. No skill writes to NetSuite, Infor M3, SharePoint, Outlook, Teams,
  Slack or Fusion, approval or not, except through a write path a
  `custom-connector` engagement explicitly granted. For Infor M3 that means
  no call outside the read table in `erp-connectors.md`. Fusion has one narrow
  exception, and it is not a write to a record:
  `design-space-explore` and `rfq-to-quote`'s design step create **new**
  documents — variants, an estimating model — and never modify an existing
  one.
- Chain 3 has no approval gate, because it writes nothing. Listing a proposal
  on a page is not a gate.
- Computing a figure is not applying a fix. Counting how many records *would*
  join under a normalization needs no approval; joining them does.
