# Contract: the geometry estimate

**Emitted by** `rfq-to-quote`, at the design step (step 7), or typed by an
estimator by hand
**Consumed by** `quote-build`, at the hours step
**Chain** 1, RFQ to quote (steps 7 to 9)
**Contract version** 1

Rules that govern every contract are in [README.md](README.md).

---

## What this carries, and what it never carries

**The part as the plant would make it, read from the customer's drawing:** the
stock, the datums, every feature with the tolerance that drives it, the setups
and the operation list. It is what `quote-build` derives hours from when no
routing for this part and revision exists, and what it cross-checks a routing
against when one does.

**It carries no hours, no rates and no prices.** Hours are derived from it by
`quote-build` after Gate 3, because hours derived from a model nobody has
confirmed are a guess with a decimal point. A geometry estimate that grew an
hours column would let an unconfirmed model price a job.

**It is an internal estimating aid and never goes to a customer.** The model
it describes was generated by the plant to estimate from. It is not the
customer's design, it is not a proposal, and nothing in it is sent. That
includes `cost_down_proposals`: a cheaper way to make the part is an idea for
the estimator, not a change offered to the customer.

**It must be hand-authorable.** Where Fusion is not connected, an estimator
can type the feature list from the drawing into this shape, and the hours step
runs on it exactly as it would on a generated one. So every model-only field
may be null, and the required core is what a person reading a print can fill
in.

---

## Header

| Field | Type | Behavior | Notes |
|---|---|---|---|
| `contract_version` | integer | Required | |
| `site` | string | Required | Rule 7 |
| `inquiry_ref` | string | Required | The intake form's `rfq_reference`, or the inquiry's own reference where the customer gave none |
| `line_no` | integer | Required | The intake form line this estimates. One estimate per line |
| `part_number` / `part_number_verbatim` | string or null | Degrades | Rule 3. Null on a new part with no number yet |
| `geometry_path` | enum | Required | `C2`, `C1`, `B`, `A`, `none`. Carried from the intake form's `geometry_path`, after any reclassification at `rfq-to-quote` step 7. See the path table below |
| `drawing_revision_priced_to` | string or null | Required | The revision every feature below was read from. Null only where there is no drawing: path A, where the estimate then supports a ROM only, and path C1, where each feature's `source_ref` names the STEP file |

### The paths

| Path | What it means | `origin` |
|---|---|---|
| `C2` | A drawing (PDF, image or text extract). The model is generated from the drawing's dimensions, tolerances and notes | `built_from_drawing`, or `hand_entered` |
| `C1` | A STEP or other 3D file, and no drawing. The file is imported and read; nothing is generated. **STEP import through the connector is unverified**, and so is reading the STEP as text without CAD. A C1 line with a drawing is C2 | `customer_step`, or `hand_entered` |
| `B` | A drawing plus a different prior part whose model on file is named as the starting point. The prior model is opened, the drawing's changes applied, and the result saved as a new document; **the prior model is never overwritten**. A new revision of the same part is C2. Where the prior model is unavailable the line falls back to C2 and the estimate says so | `adapted_from_prior` |
| `A` | Text specifications, no drawing. Built with the same calls as C2, every dimension and tolerance `from_text`. **The estimate supports a ROM only, never a firm quote** | `built_from_text`, or `hand_entered` |
| `none` | No geometry in the package — a repeat part named by number only | No estimate. Priced from its routing or actuals after Gate 3, or a question back to the customer |

## Model

| Field | Type | Behavior | Notes |
|---|---|---|---|
| `origin` | enum | Required | `built_from_drawing`, `adapted_from_prior`, `customer_step`, `built_from_text`, `hand_entered`. Per the path table above. `geometry_path` is the path that actually ran: a path B line that fell back is `C2` and `built_from_drawing` |
| `document_ref` | string or null | Degrades | The new Fusion document the model lives in. Null on `hand_entered` |
| `base_model_ref` | string or null | Optional | The prior part's model and the version it was opened at, path B only. **Never overwritten** — the producer reads its version again after the run and stops if it moved. Null on every other path, including a path B line that fell back to C2 |
| `cad_backend` | enum | Required | `fusion` or `none`. `none` on `hand_entered`, and on `customer_step` when the STEP was read as text without CAD |
| `generated_at` | timestamp with zone or null | Degrades | Rule 4. Null on `hand_entered` |
| `document_integrity` | object | Required | See below |
| `model_checks` | object or null | Degrades | Bounding box and volume read back from the model, and the hand calculation they were checked against, each with its unit |

### `document_integrity`

The Fusion connector can replay an earlier script into every later call until
Fusion restarts, which puts geometry nobody asked for into the document. So
the bodies and sketches are listed before and after every design step, and the
result travels with the estimate.

| Field | Type | Behavior | Notes |
|---|---|---|---|
| `result` | enum | Required | `clean`, `foreign_geometry`, `not_checked`, `not_applicable`. `not_applicable` only where no CAD document was opened: `hand_entered`, or a STEP read as text |
| `bodies_before` / `bodies_after` | list of strings or null | Degrades | Names as Fusion listed them |
| `sketches_before` / `sketches_after` | list of strings or null | Degrades | |
| `checked_at` | timestamp with zone or null | Degrades | Rule 4 |
| `detail` | string or null | Required when `result` is not `clean` | What was found, or why it could not be checked |

**An estimate with `foreign_geometry` is not emitted as a usable estimate.**
The step failed; the estimate exists only to say so.

## Stock

| Field | Type | Behavior | Notes |
|---|---|---|---|
| `material` | string | Required | As the drawing states it, with `source_ref` |
| `form` | string or null | Degrades | Bar, plate, round, casting. As the drawing or the material spec states it |
| `size` | string or null | Degrades | With units |
| `fit_check` | object or null | Degrades | `part_envelope`, `cleanup_allowance` (with unit and where it came from), `fits` (boolean), `flag` (string or null — what does not fit, or what fits only without cleanup) |
| `source_ref` | string | Required | |

## Datums

| Field | Type | Behavior | Notes |
|---|---|---|---|
| `datums` | list of objects | Degrades | Each: `label` (A, B, C), `feature`, `basis`, `source_ref` |
| `datums[].basis` | enum | Required | `stated` — the drawing identifies the datum feature. `inferred` — assigned from the dimension scheme because the drawing references the datum without identifying its feature. **Every `inferred` datum is shown at Gate 3** |

## Features

One row per feature or patterned feature set.

| Field | Type | Behavior | Notes |
|---|---|---|---|
| `type` | string | Required | Face, pocket, through-bore, hole pattern, fillet, chamfer, slot, thread |
| `count` | integer | Required | |
| `dimension` | string | Required | With units, as read |
| `tolerance` | string or null | Degrades | As read. Null only where the drawing gives none and no general note applies, and then it is on `unreadables` |
| `tolerance_driver` | boolean | Required | True where this tolerance, not the geometry, decides the process — a reamed bore, a KC, a flatness callout |
| `surface_finish` | string or null | Degrades | As read |
| `reading_basis` | enum | Required | `printed_callout`, `general_note`, `from_text`, `unreadable_flagged` — the same vocabulary as the intake form. **A general-note tolerance applied to a feature is reading, and cites the note**; anything else is not a tolerance at all. Path A rows are all `from_text`. A path C1 row read from a STEP file has no tolerance to read: `tolerance` null, `unreadable_flagged`, and on `unreadables` |
| `source_ref` | string | Required | View and zone, or the note number. A feature with no `source_ref` is not permitted |

## Setups and operations

| Field | Type | Behavior | Notes |
|---|---|---|---|
| `setups` | list of objects | Degrades | Each: `setup_seq`, `faces` (which faces are reached), `fixture_note`, `machine_class` (a class from `### Machining data` in the Plant context, or the class as named when that section is absent) |
| `operations` | list of objects | Required | Each: `op_seq`, `description`, `machine_class`, `setup_seq` (null for an operation off the machine), `features` (which feature rows it cuts), `outside_process` (boolean), `assumptions` (list of strings), `source_ref` |

The operation list is the plant's proposed way to make the part. **It is
confirmed at Gate 3 and only then derived into hours.**

## Tolerances, unreadables and questions

| Field | Type | Behavior | Notes |
|---|---|---|---|
| `tolerances` | list of objects | Required | Every tolerance read: `characteristic`, `value`, `reading_basis`, `source_ref`, `key_characteristic` (the drawing's KC label or null) |
| `unreadables` | list of objects | Required, may be empty | Each: what could not be read, where, and why it matters. An empty list means everything was read, and says so |
| `questions_for_estimator` | list of strings | Required, may be empty | Inferred datums, assumptions in the operation list, anything the estimator must rule on at Gate 3 |
| `cost_down_proposals` | list of objects | Optional | Each: `idea`, `why`, `what_it_would_change`. **Internal only.** Never on the customer quote and never offered to the customer: proposing a design change back is a different workflow with its own gate, and it is not built |

## Approval

| Field | Type | Behavior | Notes |
|---|---|---|---|
| `approval.status` | enum | Required | `draft`, `confirmed`, `declined`. **The skill emits `draft`, always.** Only the estimator moves it, at Gate 3 |
| `approval.by` | string or null | Required when not `draft` | The estimator who ruled |
| `approval.at` | timestamp with zone or null | Required when not `draft` | Rule 4 |
| `approval.note` | string or null | Optional | What the estimator changed or ruled on — a corrected datum, a removed operation |

Per rule 8, a consumer reads this state rather than inferring approval from
context. The skill that built the model never marks it confirmed.

---

## Worked example

PN-4471-B Rev 2, path C2, built in Fusion from the drawing. Integrity clean.
Datum A is identified on the drawing; B and C are referenced in the KC-2
feature control frame but their features are not identified, so they are
inferred and go to Gate 3.

```yaml
contract_version: 1
site: Fairview
inquiry_ref: "EH-RFQ-0912"
line_no: 1
part_number: PN-4471-B
part_number_verbatim: "4471-B"
geometry_path: C2
drawing_revision_priced_to: "2"

model:
  origin: built_from_drawing
  document_ref: "fusion://Fairview/estimates/EH-RFQ-0912_L1_PN-4471-B_R2"
  base_model_ref: null
  cad_backend: fusion
  generated_at: 2026-10-13T10:41:00-04:00
  document_integrity:
    result: clean
    bodies_before: []
    bodies_after: ["Bracket_Upper"]
    sketches_before: []
    sketches_after: ["Profile_Top", "Bore_Sketch"]
    checked_at: 2026-10-13T10:44:00-04:00
    detail: null
  model_checks:
    bounding_box: "2.000 x 1.250 x 0.750 in (model) vs 2.000 x 1.250 x 0.750 in (drawing)"
    volume: "1.687 in3 (model) vs 1.688 in3 (hand calc: block 1.875, less bore 0.147, less four corner fillets 0.040)"

stock:
  material: "4140 alloy steel bar, 2.5 in dia, MS-4140-BAR"
  form: round bar
  size: "2.5 in dia x 0.90 in cut length"
  fit_check:
    part_envelope: "2.000 x 1.250 in section"
    cleanup_allowance: "0.050 in per side, plant standard (Plant context)"
    fits: true
    flag: "Section with cleanup is 2.100 x 1.350 in, diagonal 2.496 in, against 2.5 in bar: fits with 0.004 in on the diameter. Any bar at the low end of its size tolerance will not clean up."
  source_ref: "drawing p1, MATERIAL"

datums:
  - { label: A, feature: "bottom face", basis: stated, source_ref: "drawing p1, view A, zone C3" }
  - { label: B, feature: "long side face", basis: inferred, source_ref: "drawing p1, KC-2 frame; feature not identified" }
  - { label: C, feature: "short end face", basis: inferred, source_ref: "drawing p1, KC-2 frame; feature not identified" }

features:
  - { type: face, count: 2, dimension: "0.750 in thick", tolerance: "±0.005 in", tolerance_driver: false, surface_finish: null, reading_basis: general_note, source_ref: "drawing p1, view B, zone B2; general note 1" }
  - { type: through-bore, count: 1, dimension: "Ø0.500 in", tolerance: "+0.001/-0.000 in", tolerance_driver: true, surface_finish: null, reading_basis: printed_callout, source_ref: "drawing p1, view A, zone B3; KC-1" }
  - { type: fillet, count: 4, dimension: "R0.250 in", tolerance: "±0.005 in", tolerance_driver: false, surface_finish: null, reading_basis: general_note, source_ref: "drawing p1, view A, zones A1-A4; general note 1" }
  - { type: chamfer, count: 1, dimension: "0.010-0.020 in break, all edges", tolerance: "0.010-0.020 in", tolerance_driver: false, surface_finish: null, reading_basis: general_note, source_ref: "drawing p1, general note 2" }

setups:
  - { setup_seq: 1, faces: ["top", "bore", "perimeter"], fixture_note: "vise on sawn blank, datum A down", machine_class: VMC-3AX }
  - { setup_seq: 2, faces: ["bottom"], fixture_note: "flip on soft jaws, face to thickness", machine_class: VMC-3AX }

operations:
  - { op_seq: 10, description: "Saw blank from 2.5 in bar", machine_class: SAW, setup_seq: null, features: [], outside_process: false, assumptions: ["0.90 in cut length"], source_ref: "stock" }
  - { op_seq: 20, description: "Mill profile, fillets, bore, chamfers - setup 1", machine_class: VMC-3AX, setup_seq: 1, features: ["through-bore", "fillet", "chamfer"], outside_process: false, assumptions: ["bore reamed to hold KC-1"], source_ref: "features" }
  - { op_seq: 30, description: "Face to thickness, chamfer bottom edges - setup 2", machine_class: VMC-3AX, setup_seq: 2, features: ["face", "chamfer"], outside_process: false, assumptions: [], source_ref: "features" }
  - { op_seq: 40, description: "Deburr", machine_class: DEBURR, setup_seq: null, features: ["chamfer"], outside_process: false, assumptions: [], source_ref: "general note 2" }
  - { op_seq: 50, description: "Black oxide", machine_class: OUTSIDE-FINISH, setup_seq: null, features: [], outside_process: true, assumptions: [], source_ref: "drawing p1, GENERAL, finish" }

tolerances:
  - { characteristic: "mounting bore diameter", value: "0.500 +0.001/-0.000 in", reading_basis: printed_callout, source_ref: "drawing p1, KC-1", key_characteristic: KC-1 }
  - { characteristic: "true position, mounting bore", value: "0.002 in dia at MMC, A|B|C", reading_basis: printed_callout, source_ref: "drawing p1, KC-2", key_characteristic: KC-2 }
  - { characteristic: "flatness, datum A", value: "0.001 in", reading_basis: printed_callout, source_ref: "drawing p1, KC-3", key_characteristic: KC-3 }
  - { characteristic: "all unspecified dimensions", value: "±0.005 in", reading_basis: general_note, source_ref: "drawing p1, general note 1", key_characteristic: null }

unreadables: []

questions_for_estimator:
  - "Datums B and C are referenced by KC-2 but their features are not identified. Assigned from the dimension scheme: B long side, C short end. Confirm."
  - "KC-3 flatness 0.001 in on datum A: op 30 assumes it is held by facing on the VMC, no grind. Confirm against demonstrated capability."

cost_down_proposals:
  - { idea: "Rectangular bar 1.375 x 2.125 in instead of 2.5 in round", why: "Removes most of the profile roughing in op 20", what_it_would_change: "Material line and op 20 run time. Internal only — the drawing calls for MS-4140-BAR round" }

approval:
  status: draft
  by: null
  at: null
  note: null
```

### What changes on the other paths

Only the fields that differ from the example above.

```yaml
# Path B: a different prior part's model, adapted and saved as new
geometry_path: B
model:
  origin: adapted_from_prior
  base_model_ref: "fusion://Fairview/parts/PN-4402-A v7 (version read again after the run: v7)"
  document_ref: "fusion://Fairview/estimates/EH-RFQ-0930_L1_PN-4402-C_R1"
questions_for_estimator:
  - "Adapted from PN-4402-A v7: flange_length 2.000 -> 2.394 in (drawing p1, view A, zone B2). Prior model untouched. Confirm."

# Path A: text specs, no drawing. ROM only
geometry_path: A
drawing_revision_priced_to: null
model: { origin: built_from_text }
features:
  - { type: through-bore, count: 1, dimension: "Ø0.500 in", tolerance: null, tolerance_driver: false, surface_finish: null, reading_basis: from_text, source_ref: "rfq email, para 3" }
unreadables:
  - { what: "bore tolerance", where: "rfq email, para 3", why: "no tolerance stated and no drawing; a firm price depends on it" }

# Path C1: a STEP file read without CAD
geometry_path: C1
drawing_revision_priced_to: null
model: { origin: customer_step, cad_backend: none, document_integrity: { result: not_applicable, detail: "STEP read as text without CAD (unverified)" } }
```

---

## Missing behavior for the consumer

| Situation | What `quote-build` does |
|---|---|
| No geometry estimate for a line with no current-revision routing | Degrades. After Gate 3 in Chain 1, the ladder starts at closed-job actuals if they exist, else first principles (rung 4), labelled. The internal sheet says the design step did not run and why |
| `approval.status` is `draft` | **Blocks rung 3 for that line.** Hours derived from an unconfirmed model do not reach a quote unless the estimator says so in the run; then the internal sheet records who said so and that the model was unconfirmed |
| `approval.status` is `declined` | Blocks rung 3 for that line. The ladder runs without it |
| `document_integrity.result` is `foreign_geometry` | **Blocks.** The design step failed. No hours are derived from this model |
| `document_integrity.result` is `not_checked` | Degrades. Hours may be derived after Gate 3, and the internal sheet says the integrity check did not run |
| `drawing_revision_priced_to` differs from the intake form line's `revision` | **Blocks.** The estimate was built to another revision. Return to `rfq-to-quote` step 7 |
| `geometry_path` is `A`, or `origin` is `built_from_text` | Degrades. **A ROM, never a firm quote**, labelled ROM on the internal sheet and called a budgetary estimate on the customer document, which says nothing about how it was estimated. A Gate 3 yes or an override does not make it firm |
| `origin` is `customer_step` | Proceeds after Gate 3. The internal sheet says the STEP import, or the text read of it, is unverified |
| `origin` is `adapted_from_prior` with `base_model_ref` null | **Blocks rung 3 for that line.** An adapted model that does not say what it was adapted from cannot be checked |
| A `datums[].basis` is `inferred` and `approval.status` is `confirmed` | Proceeds. The estimator ruled on it at Gate 3 |
| A feature has no `source_ref` | Blocks that feature. An unsourced feature is an inference |
| `cost_down_proposals` is present | Internal sheet only. **Never inside the customer quote**, in any wording |
| `model_checks` is null | Degrades. Say the model was not checked against a hand calculation |
