# Contract: the intake form

**Emitted by** `customer-inquiry-intake`
**Consumed by** `quote-build`
**Chain** 1, RFQ to quote
**Contract version** 7

Rules that govern every contract are in [README.md](README.md).

---

## What this has to survive

An RFQ arrives in no standard format: a PDF drawing package with "can you do
this?" in the email body, a spreadsheet of 40 line items and no drawings, a
portal export with unfamiliar field order, a phone photo of a marked-up print, or
a forwarded thread where the real requirement is in the fourth message down.

The intake form is the single consistent shape all of that collapses into. Two
properties matter most:

**Every field carries where it came from** — which file, which page — so the
estimator can verify without re-reading the package. Rule 6, and it is the
difference between a useful extraction and one that has to be checked from
scratch.

**Missing and ambiguous are separate registers.** A field that was never stated
is a different problem from one stated contradictorily in two places. The first
needs a question to the customer; the second needs a decision. Collapsing them
loses that.

---

## Header fields

| Field | Type | Behavior | Notes |
|---|---|---|---|
| `contract_version` | integer | Required | |
| `site` | string | Required | Which plant would build it, rule 7 |
| `customer` | string | Required | |
| `contact` | object or null | Degrades | Name, email, phone as given |
| `rfq_reference` | string or null | Degrades | The customer's own reference |
| `received_at` | timestamp with zone | Required | Rule 4. Drives quote turnaround, the metric this chain ships against |
| `response_deadline` | date or null | Degrades | |
| `supersedes_rfq` | string or null | Optional | Set when this revises an earlier RFQ. See below |
| `source_documents` | list of objects | Required | Every file in the package: name, type, page count |
| `field_sources` | object | Required | Field name to source_ref, rule 6 — covers every header and commercial-term field below, not just line items |

## Commercial terms

These are on the intake form. They are inquiry-level, not per line.
A stated term that never lands here is how it disappears between intake and the
quote. Sourced through the same inquiry-level `field_sources` object as the
header fields above — never nested inside a line item's own `field_sources`,
which is line-scoped.

| Field | Type | Behavior | Notes |
|---|---|---|---|
| `payment` | string or null | Degrades | As stated. Null if never stated |
| `freight` | string or null | Degrades | As stated |
| `packaging` | string or null | Degrades | As stated |
| `liability` | string or null | Degrades | As stated |

A null term is not an empty string. Null goes in the missing register. A
customer term that clashes with the plant's standard is flagged; it is not
silently accepted.

## Line items

One row per part. **A multi-attachment RFQ is one inquiry with several line
items, never several inquiries.**

| Field | Type | Behavior | Notes |
|---|---|---|---|
| `line_no` | integer | Required | |
| `part_number` / `part_number_verbatim` | string or null | Degrades | Rule 3. Often absent on a new part |
| `description` | string | Required | |
| `revision` | string or null | Degrades | |
| `quantities` | list of objects | **Required** | A structure, not a scalar. See below |
| `material` | string or null | Required | Null if never stated, and `quote-build` blocks that line. Quote the other lines and list this one as blocked |
| `specs` | list of objects | Degrades | Each: characteristic, nominal, tolerance, `reading_basis`, source_ref. See below |
| `finish` | string or null | Degrades | |
| `certifications_required` | list of strings | Degrades | |
| `required_delivery` | date or null | Degrades | Per line; lines can differ |
| `eau` | number or null | Optional | Estimated annual usage, for a repeat part |
| `geometry_inputs` | list of objects | Required, may be empty | Every file or statement the part's shape could be read from. Each: `name`, `type` (`drawing_pdf`, `drawing_image`, `drawing_text`, `step`, `other_3d`, `text_spec`, `prior_part_ref`), `revision` (string or null), `source_ref`. Empty means the package carries no geometry at all, and says so |
| `geometry_path` | enum | Required | `C2`, `C1`, `B`, `A` or `none`, classified from `geometry_inputs`. See below |
| `field_sources` | object | Required | Field name to source_ref, rule 6 |
| `line_recommendation` | enum or null | Degrades | `bid` or `no_bid` for this line alone. Lines in one RFQ often deserve different answers. |
| `line_bid_decision` | enum | Required | `draft`, `confirmed` or `declined`, for this line. Only an estimator moves it. `quote-build` quotes a line only when it is not `declined`. |

### `geometry_path` — how the shape of the part reaches the estimate

Classified per line from what the package actually holds, because it decides
what `rfq-to-quote` can do at its design step. Classifying is reading the
package; it never builds anything.

| Value | When | At the design step |
|---|---|---|
| `C2` | A drawing — PDF, image, or text extract of one | Built from the drawing. The normal case |
| `C1` | A STEP or other 3D file, and no drawing | Imported and read, nothing generated. STEP import is unverified |
| `B` | A drawing, plus a **different** prior part whose CAD model is named as the starting point ("like PN-4402-A but 10 mm longer") | The prior model is opened, the changes applied, and the result saved as a new document; the prior model is never overwritten. Without it, `rfq-to-quote` runs the line as C2 and says so |
| `A` | Written specifications only, no drawing | Built from the text, every dimension `from_text`. Any price on it is a ROM, never a firm quote |
| `none` | No geometry at all — a repeat part named by number only | Not applicable. Priced from its routing after Gate 3, or a question to the customer |

A line is classified by what the package holds, **never relabelled** to a path
it is not.

**A new revision of a part the plant has made before is `C2`, not `B`.** The
drawing is the geometry. The earlier revision is history — its routing and its
actuals are step 6's business, and a superseded routing is not a model to
adapt. `B` is only for a package that names another part's model as the
starting point. Intake cannot see the CAD vault, so where a prior model turns
up later `rfq-to-quote` reclassifies at step 7 and says so.

### `reading_basis` — how each tolerance was read

Every `specs` entry says how its value got onto the form:

| Value | Meaning |
|---|---|
| `printed_callout` | Printed against the feature on the drawing |
| `general_note` | The drawing's general tolerance note, applied to this feature. **That is reading, not inferring**: the `source_ref` cites the note as well as the feature |
| `from_text` | Stated in the RFQ text or a written spec, not on a drawing |
| `unreadable_flagged` | Present but not legible. `nominal` and `tolerance` stay null and the line goes for human review |

There is no value for a tolerance worked out from the feature type or from what
is typical, because that is not permitted at all.

### `quantities` is a structure

A quantity given as a range or with price breaks has its
structure captured and **is never averaged**. Setup cost amortizes across
quantity, so quantity breaks are the whole reason unit price drops with volume —
averaging them destroys the thing `quote-build` exists to compute.

```yaml
quantities:
  - qty: 100
    uom: each
  - qty: 500
    uom: each
  - qty: 1000
    uom: each
```

## The two registers

### `missing_register` — never stated

| Field | Type | Behavior |
|---|---|---|
| `line_no` | integer or null | Required |
| `field` | string | Required |
| `why_it_matters` | string | Required |
| `should_have_come_from` | string | Required |

### `ambiguous_register` — stated more than once, differently

| Field | Type | Behavior |
|---|---|---|
| `line_no` | integer or null | Required |
| `field` | string | Required |
| `values_found` | list of objects | Required. Each value with its `source_ref` |
| `why_it_matters` | string | Required |

## Open questions and the recommendation

| Field | Type | Behavior | Notes |
|---|---|---|---|
| `open_questions` | string | Degrades | Drafted as sendable email text, not a bullet list of field names |
| `recommendation` | enum or null | Degrades | `bid`, `no_bid`, or (from version 7) `partial`: some lines bid, some not. The roll-up of the lines' `line_recommendation`. **Never a decision** |
| `recommendation_reasoning` | list of strings | Required when `recommendation` is set | |
| `constraint_violations` | list of objects | Required when `recommendation` is set | Each: constraint, requested value, plant capability, source, and `is_hard_disqualifier` |
| `recommendation_provisional` | boolean | Required | True while any question is open. The recommendation still exists — it never waits |
| `would_change_recommendation` | list of objects | Required when provisional | Each: the open question, the line it affects (or `all`), and what that line's recommendation becomes under which answer |
| `questions_sent_at` / `questions_sent_by` | timestamp with zone / string, or null | Required once Gate 1 is passed | When, and by whom, the open questions went to the customer. **The stale clock starts here.** Set when the estimator says they sent them. |
| `hard_disqualifier_stopped` | boolean | Required | True when the constraint check ended the sequence before questions were drafted |
| `inquiry_state` | enum | Required | `open`, `stale`, or `superseded`. **Never `closed` or `declined` by this skill** |
| `stale_since` | timestamp with zone or null | Required when `inquiry_state` is `stale` | Rule 4 |
| `answers_received` | list of objects | Optional | Each answer with its date and `source_ref`, rule 6. Answers revise this inquiry; they never open a new one |
| `bid_decision_state` | enum | Required | `draft`, `confirmed` or `declined`. Rule 8 — Chain 1 gates here before the handoff |
| `bid_decision_by` | string or null | Required when state is not `draft` | Which estimator confirmed it |
| `bid_decision_at` | timestamp with zone or null | Required when state is not `draft` | Rule 4 |
| `bid_decision_basis` | object or null | Required when state is not `draft` | The recommendation the estimator ruled on, inquiry and per line, as it stood at `bid_decision_at`. |
| `bid_decision_reset` | string or null | Degrades | Set when a confirmation lapsed because re-scoring changed the recommendation: what changed, and when. |
| `paused_at_step` | integer or null | Required | The Chain 1 step the inquiry is waiting at, or null while it runs. |
| `waiting_on` | string or null | Required when `paused_at_step` is set | Who or what: *"Example Valve: answers to questions 2 and 5"*, *"estimator: Gate 2"* |
| `gates_passed` | list of objects | Required, may be empty | Each Chain 1 gate passed: `gate` (1 to 4), `by`, `at`. A Gate 3 entry also names the `lines` and `revision` it covered, and covers nothing else. |

The recommendation the skill produces is always `draft`. Only an estimator moves
it to `confirmed` or `declined`. `quote-build` reads this state rather than
inferring approval from context: a form still in `draft` is quoted only if the
estimator says so in the run, and the quote records that it proceeded on an
unconfirmed recommendation.

### `inquiry_state` and `bid_decision_state` are different axes

Confusing them is how a quiet customer silently becomes a no-bid.

`inquiry_state` is **where the inquiry is in its own life** — open, gone stale
waiting on the customer, or superseded by a revision. `bid_decision_state` is
**whether a human has ruled on it.** A stale inquiry is still `open` for
decision purposes and its `bid_decision_state` is still `draft`.

**Nothing in this contract lets a timeout become a decline.** `inquiry_state`
has no `closed` or `declined` value, and `customer-inquiry-intake` never writes
`bid_decision_state: declined` — only an estimator does.

**And a decision is never made stale.** An inquiry whose `bid_decision_state`
is `declined` is skipped by every stale check: it has been ruled on, and
surfacing it as *waiting on the customer* would put decided work back in the
unbid book.

### A confirmation covers what was shown

`bid_decision_basis` records the recommendation the estimator ruled on. If
answers arrive later and re-scoring changes it, for the inquiry or for any
line, the confirmation no longer covers it: `bid_decision_state` (and the
changed line's `line_bid_decision`) **returns to `draft`**, `bid_decision_reset`
says what changed, and Gate 2 is asked again naming the change. A stale yes
never quotes a line that has since flipped. A decline is not reset this way;
reopening it is a new decision.

### Where a paused inquiry lives between sessions

Chain 1 waits days for a customer. The intake form itself is the state. It is
saved on the private Open work page (`../replies.md`, *The open work*) as
`inquiries/<customer-slug>-<rfq_reference>.intake.txt`, never in the workspace
or the export folder, and one line per open inquiry goes in that page's
`## Open inquiries` block, pipe-separated, in this order:

```
- EH-RFQ-0912 | Example Hydraulics | file: inquiries/example-hydraulics-EH-RFQ-0912.intake.txt | paused_at_step: 5 | waiting_on: customer answers to Q1-Q3 | stale_after: 2026-11-17 | bid_decision_state: draft
```

The saved form keeps `open_questions` word for word, numbered as sent, so a new
session matches answers to questions without guessing. The line holds the
reference, the customer, the file on the page, `paused_at_step`,
`waiting_on`, `stale_after` (ISO date) and `bid_decision_state`, so a stale
check never resurfaces a declined inquiry. To resume, a new session brings in
the page, reads the line for that reference, opens the form from the page's
copy and continues at `paused_at_step`, rather than starting the inquiry
again. On quote, decline or withdrawal the line moves to `## Closed` with the
date.

### The recommendation exists even when incomplete

`recommendation` is never withheld because questions are open. It is scored on
what is known and marked `recommendation_provisional: true`, with
`would_change_recommendation` naming the specific answers that would move it.
A null recommendation means the skill could not score at all, not that it is
waiting.

When there is no capability profile, the recommendation is constraint-free and
**says so** in `recommendation_reasoning`. When there is no cost history, it
scores on capability and dates alone and **says so** there. Those two caveats
are prose on the recommendation, not flags.

## Drawings are never inferred from

Where a drawing is an image with no dimensions in text, extract what is visible
and mark the line for human review. **Never infer a tolerance from a drawing.** A
`specs` entry with no `source_ref` is not permitted, and neither is one with no
`reading_basis`.

**Two drawing facts go on the missing register when they are absent or in
doubt.** A drawing with no revision: the quote has to say which revision it is
priced to, and nobody can. And a change the customer mentions as pending — "engineering
may open up the bore in the next rev": recorded as a risk to the revision being
quoted, with the customer's words as its source, because a quote priced to a
revision about to be replaced is priced to the wrong part.

## Revisions of an earlier RFQ

`supersedes_rfq` links rather than duplicating. A revised RFQ that creates a
second inquiry is how a plant ends up quoting the same job twice against
different requirements.

---


## Worked example

One line, quotable, with a real constraint violation:

```yaml
contract_version: 7
site: Fairview
customer: "Example Aerospace"
contact: { name: "Dale Corwin", email: "dcorwin@example-aerospace.example" }
rfq_reference: "EA-RFQ-2291"
received_at: 2026-09-08T08:14:00-04:00
response_deadline: 2026-09-15
supersedes_rfq: null
payment: "Net 30"
freight: "FOB Fairview"
packaging: null
liability: "Customer's standard flow-down, including consequential damages"
source_documents:
  - { name: "EA-RFQ-2291.pdf", type: pdf, pages: 1 }
  - { name: "4471-B-drawing.pdf", type: pdf, pages: 3 }
field_sources:
  customer: "EA-RFQ-2291.pdf:p1"
  contact: "EA-RFQ-2291.pdf:p1"
  rfq_reference: "EA-RFQ-2291.pdf:p1"
  received_at: "EA-RFQ-2291.pdf:p1"
  response_deadline: "EA-RFQ-2291.pdf:p1"
  payment: "EA-RFQ-2291.pdf:p1"
  freight: "EA-RFQ-2291.pdf:p1"
  liability: "EA-RFQ-2291.pdf:p1"

line_items:
  - line_no: 1
    part_number: PN-4471-B
    part_number_verbatim: "4471-B"
    description: "Upper bracket, machined aluminium"
    revision: "B"
    quantities:
      - { qty: 250, uom: each }
      - { qty: 1000, uom: each }
    material: "6061-T6 aluminium"
    specs:
      - { characteristic: "true position, 4x mounting holes", nominal: "0.0005 in", tolerance: "max", reading_basis: printed_callout, source_ref: "4471-B-drawing.pdf:p2, view A, zone C4" }
      - { characteristic: "flange thickness", nominal: "0.250 in", tolerance: "±0.005 in", reading_basis: general_note, source_ref: "4471-B-drawing.pdf:p2, view B, zone B2; general note 1" }
    geometry_inputs:
      - { name: "4471-B-drawing.pdf", type: drawing_pdf, revision: "B", source_ref: "4471-B-drawing.pdf:p1, title block" }
    geometry_path: C2
    finish: "clear anodize"
    certifications_required: ["AS9100", "material cert"]
    required_delivery: 2026-11-03
    eau: 4000
    line_recommendation: bid
    line_bid_decision: draft
    field_sources:
      material: "4471-B-drawing.pdf:p1"
      quantities: "EA-RFQ-2291.pdf:p1"
      required_delivery: "EA-RFQ-2291.pdf:p1"

missing_register:
  - line_no: 1
    field: packaging
    why_it_matters: "Anodized parts ship with interleaving; unpriced if unstated."
    should_have_come_from: "customer terms page"

ambiguous_register:
  - line_no: 1
    field: required_delivery
    values_found:
      - { value: "2026-11-03", source_ref: "EA-RFQ-2291.pdf:p1" }
      - { value: "week of Nov 10", source_ref: "EA-RFQ-2291.pdf:p2" }
    why_it_matters: "A week's difference decides whether current shop load can absorb it."

open_questions: |
  Dale — two things before we can firm this up.
  1. The RFQ lists 3 November on page 1 and the week of 10 November on page 2.
     Which is the commitment?
  2. Is there a packaging spec for the anodized parts, or should we quote our
     standard interleaved cartons?

recommendation: bid
recommendation_provisional: true
would_change_recommendation:
  - question: "Is the material 4130 or 4140?"
    line: 1
    becomes: "no_bid if 4140 — that tolerance has never been held in 4140 on this process"
hard_disqualifier_stopped: false
inquiry_state: open
stale_since: null
answers_received: []
bid_decision_state: draft
bid_decision_by: null
bid_decision_at: null
bid_decision_basis: null
bid_decision_reset: null
questions_sent_at: null
questions_sent_by: null
paused_at_step: 4
waiting_on: "estimator: Gate 1, send the open questions"
gates_passed: []
recommendation_reasoning:
  - "Material, process and size envelope are all within demonstrated capability."
  - "One tolerance is below demonstrated capability on this process; see constraint_violations."
  - "Comparable closed work order WO-71160 on PN-4402-A returned 22% gross margin at similar volume."
constraint_violations:
  - constraint: "true position on 3-axis milling"
    requested: "0.0005 in"
    plant_capability: "0.002 in demonstrated"
    source: "## Plant context, site Fairview capability"
```

The manufacturability check runs **before** the recommendation, deliberately, so
a job that cannot be built as specified is caught at intake rather than after
someone has priced it. That ordering is the point, and the contract preserves it
by carrying `constraint_violations` alongside the recommendation it informed.

---

## Missing behavior for the consumer

| Situation | What `quote-build` does |
|---|---|
| A line has no quantity, or `material` is null | **Blocks that line.** Quote the others, list what is blocked and why |
| `quantities` has one entry where breaks were requested | Degrades. Quote what is there and state that breaks were not captured |
| `specs` entry has no `source_ref` | Blocks that spec. An unsourced tolerance is an inference, not a requirement |
| `ambiguous_register` has an entry on a field the quote depends on | Degrades. Quote against one value, name which, and state the other explicitly |
| `recommendation` is `no_bid` | Degrades. It is a recommendation, not a decision. Proceed if the estimator says to |
| `bid_decision_state` is `draft` | Degrades. Chain 1's **second** gate (the estimator confirming bid/no-bid at step 5) has not been passed. Chain 1 has four: Gate 1, sending the open questions at step 4; Gate 2, bid/no-bid at step 5; Gate 3, confirming the design, tolerance reading and operation list at step 8; Gate 4, releasing the quote at step 11. Quote only if the estimator says to in the run, and record on the quote that it proceeded on an unconfirmed recommendation |
| `bid_decision_state` is `declined` | **Blocks.** The estimator has declined this inquiry. Reopening it is a new decision, not a quote |
| A line's `line_bid_decision` is `declined` | **Blocks that line.** Quote the others, and list the declined line as not quoted, by the estimator's decision |
| `recommendation` is `partial` | Degrades. Read `line_recommendation` per line; quote the lines whose decision is not `declined` |
| `bid_decision_reset` is set | Degrades. The earlier confirmation lapsed. Treat the form as `draft` and name what changed |
| `recommendation_provisional` is true | Degrades. Quote if the estimator says to, and record on the quote which answers were still outstanding — they are the assumptions the price rests on |
| `hard_disqualifier_stopped` is true | Degrades. The plant cannot build this as specified. Quote only on an explicit override, and carry the disqualifying constraint onto the exclusions list |
| `inquiry_state` is `stale` | Degrades. Quote with exclusions naming the unanswered questions, or do not quote. **Never read stale as declined** |
| `inquiry_state` is `superseded` | **Blocks.** A later revision of this inquiry exists. Quote that one |
| `field_sources` absent | Blocks. Without provenance the estimator cannot verify anything |
| `geometry_path` is absent (a version 5 form) | Degrades. `rfq-to-quote` classifies the line itself from `source_documents` before the design step, and says it did |
| `geometry_path` is `A` | Degrades. No design step runs. Any price on the line is a ROM, never a firm quote, and the customer quote says so |
| A `specs` entry has no `reading_basis` | Degrades. Treat the tolerance as unverified and list it for the estimator at Gate 3 |
| `revision` is null on a line with a drawing | Degrades. Quote only with the revision named as unknown in the assumptions, and the missing-register row kept |
| A commercial term is null | Degrades. Quote against the plant's standard for that term, name the assumption on the exclusions list, and keep the missing-register row |
