# What a reply holds — documents, records, memory and names

**Shared across every skill.** Four rules about what goes in front of the
person and where things are kept.

---

## Documents are printed in full; records are summarised

A **document** is what a person reads, signs or sends: the quote, the cost
sheet, the NCR, the 8D, the RFQ package, an email draft, the morning report,
the intake form. **It is printed in the reply, in full.** Saving a copy to a
file as well is fine; a file *instead of* the reply is not. The person reads
the reply, and every delimited block and outbound check lives in it.

### Reports are the exception: a short reply when the page was written

The morning report, the Operations page and the supplier bid comparison are
read on a page, not in the chat. For
the bid comparison the headline is the provisional recommendation and its main
tradeoff, the exceptions are the requirements still open before an award, and
the decision waiting is the next-step question. **When this run wrote the full page
somewhere the person can open** (a publish returned its URL, or the page was
saved as an HTML file and the reply names the file), the reply is a summary
of about 150 words. **200 words is a hard limit: count before sending.** Each
item below is one sentence; an exception or a decision is the thing and its
number, with the explanation left on the page.

1. Safety first, one line per item: a safety-flagged record, a record under
   *"Blocked — safety status unknown"*, or *"Safety status: not assessed"*.
   Lockout lines come first, in full, and do not count toward the limit.
2. The site, the production day, and the freshness state in one line: data
   complete, or the gap.
3. The headline: good output against plan, and OEE or why it is not computed.
4. Up to three exceptions, one line each.
5. The decisions waiting today, or *"No decisions waiting today."*
6. Where the full page is: the URL or the file path.

No tables, logs or methods in the summary; they are on the page. Every
number in the summary is one the page prints. **This is for the whole
report only.** A request that picks sections or skips some ("freshness and
the rankings, skip OEE this time"), a question, a record the person asked to
see, or text to paste is answered in the reply in full, in report order, as
always; the page may still be saved as well. **When nothing could be written**
(no file writer and no publish), the page is printed in the reply in full, as
above. Where a skill offers "the page in the conversation", a saved file named
in the reply is that offer. Documents someone signs or sends (quotes, NCRs,
8Ds, RFQ packages, email drafts) are always printed in full.

### Saved copies: Word for documents, Excel for tables, never .txt

When a document is also saved as a file, and it should be wherever the person
downloads from a file card (Cowork), the file is one a plant opens without
thinking about it:

| What it is | File |
|---|---|
| A controlled document: customer quote, supplier RFQ package, NCR, escape notification, 8D, trade study memo | `.docx` |
| A table someone works in: internal cost sheet, bid comparison, ranked candidates, scrap or downtime lists | `.xlsx` |
| A report or dashboard | the HTML page, per `artifact-style.md` |
| A record (contract payload, day record, register row) | its contract's format, as below |

**Never `.txt` or `.md` for a document.** A plain-text quote reads as a draft
nobody finished, and it is what a person gets when no format is named.

- **How.** Use the session's Word or Excel skill where there is one (Cowork
  has both); else `python-docx` or `openpyxl` where already installed. Never
  install a package for it and never hand-build the file's XML: a file Word
  cannot open is worse than none. With no writer, write no file and say so in
  one line: *"No Word copy this session: no Word writer available."* The
  reply already holds the document.
- **The plant's template.** A controlled document keeps the structure
  `onboarding` captured. Where that example is a `.docx` in the documents
  folder, start the Word copy from that file; otherwise use a plain layout
  and keep the *template not on file* flag the document already carries.
- **What goes in which file.** The customer's file holds only what the
  sendable block holds. Internal figures (hours, rates, margin, the cost
  build-up) go in their own file, the internal cost sheet, and never into the
  customer's.
- **Names.** What it is and its reference: `quote-Q-EXAMPLE-MEDICAL-4402A-01.docx`,
  `cost-sheet-Q-EXAMPLE-MEDICAL-4402A-01.xlsx`, `NCR-2026-0141.docx`. Name each file in
  the reply.

A **record** is a handoff to another skill or a store: a contract payload (a
downtime record, a geometry estimate), a register row, a pulse day record, a
supplier bid record, a selection record, a sourcing-event row. **It is never
pasted into the reply as a raw YAML or JSON block.** A quality manager, a
buyer or an estimator should not have to read 150 lines of field names to
find out what happened.

Instead:

1. **Save the full record** where its contract says, or to a file next to the
   run's other outputs, and **name the file** in the reply.
2. **Show a short table of the fields a person decides on**, under their
   contract names so nothing is lost in translation — the key, the status,
   and whichever of these the record has: `fields_missing`, `data_complete`,
   `decided_by`, `decided_at`, `follows_recommendation`, `actuals_confidence`,
   `geometry_path`, `reading_basis`, `approval`. One row per record, or one
   row per field for a single record. Never more than about a dozen rows.
3. **If the record cannot be saved** (no write access this session), print it
   in full, **as a table, not a code block**, marked *not stored — paste this
   back next time*.

The person can always ask for the raw record ("show me the YAML"). Then print
it.

## Where the plant's memory lives

### The plant setup, the rates and the open work: three private pages

The plant profile and the plant's rates are written once, by `onboarding`, and
every later run finds them with no folder, no project and nothing to upload.
**Every skill that reads the profile or a rate first runs, from the task's own
folder (never from inside the plugin's folder, which the script refuses)**

    python3 -I <this skill's folder>/../../shared/scripts/plant_setup.py find

**and does its `setup_page_first` step before anything else.** That step lists
the user's artifacts for two private pages and brings them into the task:

| Page | File | Holds |
|---|---|---|
| `Plant setup: <company>` | `setup/plant-context.txt` | The `## Plant context` block. No rate values, so it can be shared with teammates |
| `Plant rates: <company>` | `setup/plant-rates.txt` | The `## Plant rates` block: each rate's value, state, who gave it and when. Its readable view shows states only. It stays private |
| `Open work: <company>` | `setup/open-work.txt`, plus `inquiries/` and `sourcing/` | The three working blocks, the paused intake forms and the bid records. Its readable view shows references and states, never a price. Private |

The pages are read and published with the artifact tools: `Artifact` in
Claude Code, `mcp__claude-artifacts__*` in Cowork. Either counts. An older page
may hold the same file as `.md` (`setup/plant-context.md`,
`setup/plant-rates.md`); read that when the `.txt` file is not there.

Then read the profile at `profile_path` and any rate at `rates_path`. **No page
and no file at `profile_path`:** read the `## Plant context` block from
`CLAUDE.local.md` (Claude Code) or the project's memory (Cowork); that is an
older profile. No
artifact tools, or a call to them refused: use the files as printed and say
nothing about a page.

**Saving** (onboarding's yes, or a value written back later): write the files
at `profile_path` and `rates_path`, then follow `install`'s
`after_any_change`, or for a first save: `render` each file (`--kind rates` for
the rates file), read the page itself before publishing when it already exists,
publish with the `file_path` and `files` printed, read the file back, and give
`saved`'s line word for word. `"yes, folder only"` skips the pages; in Cowork
the files then last only for this task, so say so. A rate value never goes in
the setup file: `render` refuses it.

### The open work: `Open work: <company>`

Three blocks persist between conversations: `## Dashboards` (the dashboard
URLs, `live-dashboard.md`), `## Open inquiries` (one line per paused RFQ,
`contracts/intake-form.md`) and `## Sourcing events` (the supplier tracker,
`supplier-quote-request`). With them go the files they point to: each paused
intake form (`inquiries/<customer-slug>-<rfq_reference>.intake.txt`) and each
ingested bid record and selection record
(`sourcing/<event-id>/<supplier-slug>.bid.txt`, `decision.txt`). All of it
lives on the third private page, **in Claude Code and in Cowork alike**
whenever the artifact tools exist, so a new chat with no project and nothing
attached picks up where the last one stopped. The headings are unchanged; a
paused line closed out (quoted, declined, withdrawn; an event decided and
closed by the buyer) moves to `## Closed` with its date, and its files are
dropped 90 days later. A Closed line reads `- <reference> | <state> <close
date>`: the close date is the first date after the reference.

**Finding it**, in this order, every time a skill reads or writes one of the
three blocks:

1. **The page.** `find`'s `setup_page_first` step brings it in when it exists:
   `install --kind work`, then the blocks are at `work_path` and the files
   beside it.
2. **An older block**: no page, but a block kept in memory
   (`CLAUDE.local.md` in Claude Code, the project's memory in Cowork).
   Read it. On this skill's next write, move it: `migrate --from <that file>
   --company <company>`, publish, check `saved`, then say *"Moved your open
   RFQs and supplier tracker to your Open work page. The old copy in [where]
   is untouched; you can delete it."* Never delete or keep writing to the old
   copy. A line whose intake file cannot be found keeps `file: missing`; ask
   for the RFQ when it is resumed.
3. **A table the person pastes**, as before. Never reconstruct a send history.
4. **Nothing found**: ask, as before.

**More than one `Plant setup:` page and no company named: ask which plant
before reading any page.** A company's open work is the page titled exactly
`Open work: <company>`, the same company string as its setup page. Never merge
two companies' open work. No setup page at all: create the Open work page
anyway, titled from the company the person names; if they name none, ask.
Never "unnamed plant".

**Writing** needs no approval gate: it is the person's working record, not
plant configuration, and the gates inside each workflow are unchanged.
Change one block, or one entry in it, with

    python3 -I <this skill's folder>/../../shared/scripts/plant_setup.py put --block "<block>" --entry <reference or event id> --text-file <file holding the new text> [--company "<company>"] --by <skill>

(`--remove` drops the entry). Every other block and every other file is left
byte for byte. Write an intake form or bid record as a `.txt` file at the path
its line names, under `work_path`'s folder. Then save the page in the same
turn: `put` prints `after_any_change` (prune, render, read the page just before
publishing, publish, read every file back, `saved`). A first save publishes
without a URL, titled as `render` prints. If the publish is refused because a
newer version exists, re-read it, `install` it, re-run only this run's `put`
and publish again; never force; after two refusals stop and print the block,
marked not saved.

**The skill's own result is what opens, never a memory page.** The person
sees the artifact published last. When a run publishes its own result (a
dashboard, a register, a report page) and also saves one of the three pages,
save the page first and publish the result last. Where the order can't be kept
(a first run that needs the result's URL for `## Dashboards`), finish by opening
the result (`Artifact` action `open` with its URL, or the same call in
`mcp__claude-artifacts__*`) and end the reply with the result's link. Never end
on the setup, rates or Open work page unless saving it was the whole request.

**Say "saved to your Open work page" only after `saved` returned `ok: true` in
this run.** Otherwise print the block (and the form) in the reply, marked
*Not saved to your Open work page: [reason]*. Example: *"Saved the sourcing
tracker to your Open work page."*

**No artifact tools, or a call refused:** write the blocks to `CLAUDE.local.md`
at the workspace root (Claude Code) and the files to `plant-setup/open-work/`
beside the task, and say once that they last only as long as that folder. If
the workspace is a git repository and `CLAUDE.local.md` is not ignored, add it
to `.gitignore` and say so. **Never** in the export folder, a shared or synced
folder, or a file a repository commits.

## Who said yes is asked, never inferred

An approval, a decision, a confirmed rate or a selection record carries **the
name the person gave**. It is never taken from the session account, an email
address, git config, the operating-system user, or a file's metadata — the
person at the keyboard is often not the person whose name belongs on a quote
release or a supplier award.

If the name has not been given in the conversation, **ask once**, in the same
turn as the request for the yes: *"Who should I record as approving this?"*
If they decline, record `not given` and say so. Never fill it in.

## A system the profile lists as file-based is not "waiting to be connected"

When the `### Systems` section says a system is `file`, that is the plant's
decision, recorded at onboarding. A skill working from that system's exports
says so — *"NetSuite: from the export, per your profile"* — and does **not**
tell the person it "needs authorising" or give connector setup steps, unless
they ask how to connect it. Where data a connector would have supplied is
missing, name the export or document that would supply it.

A system the profile lists as `live` that turns out not to be live this
session is different: say it is not live right now, and give its setup row
from `../skills/custom-connector/reference/known-systems.md`, word for word.
