---
name: customer-inquiry-intake
description: "Reads a customer RFQ in whatever shape it arrived — a PDF drawing package, a 40-line spreadsheet, a portal export, a phone photo of a marked-up print, or a forwarded thread where the real requirement is four messages down — and pulls specifications, quantities and dates into one consistent intake form with every field traceable to the file and page it came from. Records how each tolerance was read and which geometry path each line takes. Reports what was never stated separately from what was stated two different ways. Checks the request against what the plant can actually build before asking the customer anything, drafts the questions back as sendable text, and returns a provisional bid/no-bid that names which unanswered question would change it. Use when someone says \"an RFQ came in,\" \"can we quote this,\" \"should we bid this job,\" \"read this inquiry,\" or \"what's missing from this RFQ?\""
compatibility: "Requires none. Reads Microsoft 365 mail, attachments and document libraries, and the ERP (Oracle NetSuite or Infor M3) for closed-work-order actual cost and quote history. Runs on a pasted email or an uploaded PDF with no connector. Never infers a tolerance from a drawing, never computes machine hours, never asserts a no-bid as a decision, and never closes an inquiry because a customer went quiet."
---

# Customer Inquiry Intake

An RFQ is a customer asking *what would this cost, and when could I have it?*

In make-to-order manufacturing there is **no standard format**, and the
estimator's first job is always the same one: extract the specs, quantities,
dates and terms into a consistent shape, and work out what is missing. That
extraction is mechanical, high-volume, and currently done by the most expensive
person in the department.

**Quick start**

```
→ Ingest everything as ONE inquiry, however many attachments arrived
→ Extract into the intake form; every field cites its file and page
→ Per line: what geometry arrived, and its path (C2 drawing, C1 STEP, B prior part, A text, none). A text-only line is a ROM at most
→ Per tolerance: how it was read. A general note applied to a feature is reading, and cites the note
→ Split what was never stated from what was stated two ways. Two registers
→ Check manufacturability FIRST. A hard disqualifier stops here, before we ask the customer anything
→ Draft the questions back as a sendable email, not a checklist
→ Recommend bid or no-bid PROVISIONALLY — never wait for answers; name which answer would change it
→ Answers re-enter at extract, not at scoring. Re-score and say what moved
→ No reply? Surface as stale. Stale never cancels, declines or closes
→ Never infer a tolerance. Never decide. Recommend
→ Stop at the registers, the questions and the bid/no-bid. No hours, no cycle times, no costing — that is quote-build's
```

---

## Inputs

**First, find the plant setup:** from the task's own folder (never `cd` into the plugin), run
`python3 -I <this skill's folder>/../../shared/scripts/plant_setup.py find`, do its `setup_page_first` step, then read the profile at
`profile_path` and any rate at `rates_path`, per `../../shared/replies.md`.

| Input | Source | Form |
|---|---|---|
| The RFQ itself | M365 Outlook mail and attachments, or a SharePoint folder | PDF, XLSX, DOCX, image, email body |
| Prior quotes for similar parts | M365 documents, NetSuite quote history. Infor M3 gives none (`../../shared/erp-connectors.md`): documents only | Documents and connector |
| Plant capability profile | `## Plant context`, captured during `onboarding` | Config |
| Plant constraint set | `## Plant context` | Config |
| Actual cost on comparable prior jobs | `production_work_orders` actual-cost columns in the dataset: NetSuite, Infor M3, or any ERP `custom-connector` mapped | Dataset |

---

## Workflow

### Step 1 — Ingest

**First, look for it on the Open work page.** Before building a form, look
for the RFQ reference (or the customer and part) in `## Open inquiries`
(`../../shared/replies.md`, *The open work*). If it is there, resume that form
from the page at its `paused_at_step` rather than starting a new one. **The
reply's first line says so:** *"Picking up EH-RFQ-0912 from your Open work
page, paused at step 5."* An
answer pasted into a new chat with nothing attached is enough to resume.

Accept an email with attachments, a folder, or a pasted document.

**A multi-attachment RFQ is one inquiry with several line items, never several
inquiries.** Different parts in one package legitimately carry different dates
and quantities; the form holds those per line.

Detect whether this revises an earlier RFQ and **link rather than duplicate**.
Read `reference/arrival-formats.md`.

### Step 2 — Extract into the intake form

Header, line items, quantities as a structure, specs, dates, commercial terms.

**Every extracted field carries its source — which file, which page** — so the
estimator can verify without re-reading the package. An estimator who cannot
trace a number will re-derive all of them, and the skill has saved nobody
anything.

**Never average a quantity range or a set of price breaks.** Setup amortizes
across quantity, which is the whole reason unit price drops with volume.

**Read the drawing fully, callout by callout.** Every dimension and tolerance
with its view and zone; the datums as the drawing identifies them; every key
characteristic by its label. **Each `specs` entry records its
`reading_basis`**: `printed_callout`, `general_note`, `from_text` or
`unreadable_flagged`. **Applying the drawing's stated general tolerance to a
feature that carries no callout is reading, not inferring** — cite the note
beside the feature. Assigning a tolerance from what is typical is still never
done.

**Per line, record the geometry that arrived and classify its path.** List each
file or statement the part's shape can be read from in `geometry_inputs` —
name, type, revision, source — and set `geometry_path`:

| Path | The package holds | What it means downstream |
|---|---|---|
| `C2` | A drawing — PDF, image or text extract | The normal case |
| `C1` | A STEP or 3D file and no drawing | Imported and read, nothing generated. STEP import is unverified |
| `B` | A drawing plus a **different** prior part's model named as the starting point | That model is adapted and saved as new; without it, C2 |
| `A` | Written specifications, no drawing | Built from the text. A ROM at most, never a firm quote |
| `none` | A part number only — a repeat part | Priced from its routing after Gate 3, or a question |

Classifying is reading the package; it never builds anything, and **a line is
never relabelled to a path it is not**. **A new revision of a part we have run before
is `C2`**: the drawing is the geometry, and the earlier revision's routing and
actuals are history for `quote-build`, not a model to adapt. Do not tell the
estimator the old routing is where pricing will start — a routing for another
revision is superseded.

### Step 3 — Flag missing and ambiguous, separately

**Never stated** is a different problem from **stated two different ways.** The
first needs a question to the customer; the second needs a decision. Each
register carries why it matters, and the ambiguous one carries every value found
with its source.

Never silently resolve an ambiguity — not to the later value, not to the
stricter one. Read `reference/registers.md`.

**Two drawing facts always reach the missing register.** A drawing — or a
part — with no revision stated: the quote must say which revision it is priced
to, and nobody can yet. And **a change the customer mentions as pending**
("engineering may change the port thread"): a risk to the revision being
quoted, with the customer's own words as its source. Both become questions in
Step 5.

### Step 4 — Check manufacturability, before anything goes to the customer

Check the request against the plant's known constraints — materials, processes,
size envelope, demonstrated tolerance capability, certifications held — on
whatever is stated so far. **The envelope and the tolerances read off the
drawing count as stated**, with their source: a 0.002 in true position read
from KC-2 is checked against demonstrated capability like any other stated
requirement.

**Report each violated constraint specifically**, never as a general fail.
"0.0005 in true position is below this plant's demonstrated capability on this
process" is actionable; "does not meet plant capability" is not.

**A hard disqualifier stops the sequence here.** Wrong process entirely, outside
the size envelope, a certification the plant does not hold — return a no-bid
recommendation with its specific reason, before any questions go out. There is
no point asking a customer five questions about a part the plant physically
cannot make.

Two limits on that stop, and both matter:

- **It stops the automated sequence, not the inquiry.** The estimator can
  override and proceed. The inquiry stays open.
- **Only violations determinable from stated facts qualify.** Anything resting
  on a field that is missing is a *scoring input* for step 6, not a stop. A
  disqualifier inferred from a blank is a guess.

Softer concerns — tight but achievable tolerances, an awkward material, a date
that looks difficult — carry forward to step 6 as scoring input rather than
stopping the flow.

### Step 5 — Draft the questions back

One clear list, written **as an email the estimator can send**, in the order a
person would ask, with enough context that the customer can answer without
opening the file again.

A bulleted list of field names is a to-do list. A short note is what gets the
answer back today.

**Keep the email word for word in the form's `open_questions`, numbered as
sent**, so a later chat matches each answer to its question without guessing.
If the estimator says they changed it before sending, store their version.

### Step 6 — Score the provisional bid/no-bid recommendation

Against capability, against the constraint check above, and against **actual
cost on comparable closed work orders** rather than standard cost — because
actual cost is the number that says whether the last job of this kind made
money.

Cite each comparable as of the date its work order closed, and say how old it
is. A comparable from two years ago was priced in a different material market,
and an estimator weighing it needs to know that without going to look.

**Score each line, then roll up.** Each line gets its own
`line_recommendation`; the inquiry's is `bid`, `no_bid` or `partial`, and each
entry in `would_change_recommendation` names the line it moves. "No-bid line 1"
lives in those fields, never only in prose, because `quote-build` reads the
fields to decide which lines to quote.

**This runs immediately on what is known. It never waits for the customer's
answers.** Most RFQs arrive with at least one gap, so a recommendation that
blocked on answers would stall on nearly all of them — which defeats the point
of the skill.

**While questions are open the recommendation is marked provisional, and it
names which specific unanswered questions would change it** — *"if the material
is 4140 rather than 4130 this becomes a no-bid."* That tells the estimator which
answer to chase rather than chasing all of them equally, and it is the
difference between a recommendation and a guess wearing one's clothes.

**Recommend with reasoning. Never decide.** The skill does not know about the
customer relationship or the strategic reason to take a marginal job. Read
`reference/bid-no-bid.md`.

**This skill stops at the registers, the questions and the bid/no-bid.** The
actual-cost evidence the score rests on is cited — work order, date, outcome —
and that is all. **No machine hours, no setup or cycle times, no per-operation
work content, no comparables analysis and no costing**: those are
`quote-build`'s, derived from the ladder after Gate 3. An hours figure written
here would be a second, unlabelled estimate of the same job, and the quote
would have to pick between them.

### Step 7 — Fold in the answers, and handle the ones that never come

**An answer is new source material, so it re-enters at step 2, not here.** It is
extracted like anything else, with its own source reference; the gaps register
shrinks; and step 6 re-scores on the fuller picture. It is a **revision of the
existing inquiry, never a new one** — the same mechanism a revised RFQ uses.

**Where an answer flips the recommendation, say plainly that it changed and
why.** A recommendation that silently reverses between two readings is worse
than either version of it.

**After a configurable interval with no reply, surface the inquiry as stale** —
with its provisional recommendation and its still-open questions attached — so
the estimator either quotes it with exclusions or drops it deliberately. The
interval is `MFG_RFQ_STALE_DAYS`, else the profile's *RFQ stale after* line,
else **5 business days, stated as the default, not plant-set**. There is always
an interval: an unconfigured plant whose inquiries never go stale is the unbid
book this rule exists to prevent. Check it every time this skill or
`rfq-to-quote` runs, reading `stale_after` from the Open work page, so a new
chat surfaces stale inquiries with nothing attached. The clock starts at `questions_sent_at`; with no send
recorded, it starts at `received_at` and says so. An inquiry already declined
is never surfaced as stale.

**Stale is a visibility change, never a status change.** The skill does not
cancel, decline, close or no-bid an inquiry because a customer went quiet. It
stays open, with its provisional score and open questions intact, and the
decision stays the estimator's.

This step is not optional. Silently aging out is the single most common way an
RFQ joins the unbid book — the number this skill exists to reduce.

---

## Approval gates

**Nothing goes to the customer.** The open questions are drafted as sendable
text and **the estimator sends them — that is Chain 1's first gate.** Microsoft
365 is read-only by default and no mail is sent on anyone's behalf.

**The bid/no-bid is a recommendation the estimator confirms** — Chain 1's second
gate, and what makes the chain valuable rather than merely fast. It sits after
the questions rather than at the very front because a sound call often needs
those questions already in flight, but it is still ahead of every costing step.
`quote-build` proceeds on a `no_bid` if the estimator says to, because it is a
recommendation and not a verdict.

The intake form leaves this skill with `bid_decision_state: draft` every time.
Only an estimator moves it to `confirmed` or `declined`, and the form records
who and when. Never emit a state other than `draft` — the gate is theirs to
pass, and a form that arrives at `quote-build` already marked confirmed by the
skill that wrote it is not a gate at all.

Nothing is written back to the ERP.

---

## Output

**Every document this skill produces is printed in the reply, in full.**
Saving a copy to a file as well is fine, as Word or Excel per `../../shared/replies.md`, never `.txt`; a file *instead of* the reply is not.
The person reads the reply, and every delimited block and outbound check lives
in it — a document only on disk has been neither seen nor checked.
**A record handed to another skill is saved and summarised, never pasted as
raw YAML**; memory blocks are written where the plant's memory lives; and the
name on an approval is asked, never taken from the account. All three per
`../../shared/replies.md`.

**The intake form** — per `../../shared/contracts/intake-form.md`, in exactly
the shape `quote-build` consumes. Customer and contact, RFQ reference, dates
received and due, commercial terms as stated (payment, freight, packaging,
liability), and per line: part and description, revision, quantities with their
breaks, material, key specs and tolerances each with its reading basis, finish,
certifications, per-line delivery date, estimated annual usage for a repeat
part, and the line's geometry inputs and geometry path.

**Print the form itself, with its field names**, as a field table (field,
value, source, reading basis), not a YAML block —
`geometry_path: C2`, each tolerance with its `reading_basis` and `source_ref`
— after the summary, not in place of it. A summary that says "line 1 is C2"
is not the form: `quote-build` and the estimator check the fields, and a field
nobody printed is a field nobody checked.

Flag a customer term that clashes with the plant's standard. Do not silently
accept it.

**Open questions** — drafted as sendable email text.

**Missing register** — never stated: the field, why it matters, where it should
have come from.

**Ambiguous register** — stated more than once: every value with its source, and
why the difference matters.

**Bid/no-bid recommendation** — with reasoning and the specific constraint
violations behind it. Marked **provisional** while questions are open, naming
which unanswered questions would change it, and re-scored when answers land with
a plain statement of what moved.

**Staleness** — where the configured interval has passed with no reply, the
inquiry is surfaced as stale with its provisional recommendation and open
questions attached. It remains open.

The intake summary renders in the house artifact style
(`../../shared/artifact-style.md`); the questions to the customer are plain
sendable text.

---

## Edge cases and failure modes

- **The drawing is an image with no dimensions in text** — extract what is
  visible and mark the line for human review. **Never infer a tolerance from a
  drawing.**
- **A feature with no callout, under a general tolerance note** — apply the
  note, `reading_basis: general_note`, citing the note. That is reading.
- **No drawing revision, or a change the customer says is coming** — both on
  the missing register, both as questions.
- **Asked for hours or a price at intake** — say that is `quote-build`'s step,
  after the bid is confirmed. Do not estimate them here.
- **Quantity given as a range or with price breaks** — capture the structure.
  Never average.
- **This RFQ revises an earlier one** — detect and link. Do not create a
  duplicate inquiry. **Customer answers to open questions use the same
  mechanism** — they revise the existing inquiry, they do not start a new one.
- **The customer never answers** — after the configured interval, surface as
  stale with the provisional recommendation and open questions attached. The
  inquiry stays open; **a timeout is never a decline.** Never let it go quiet
  either — that is how the unbid book grows.
- **Answers arrive that flip the recommendation** — re-score and **say plainly
  that it changed and why.** A recommendation that silently reverses between
  readings is worse than either version.
- **A hard disqualifier is only arguable from a missing field** — that is not a
  disqualifier. It is a scoring input. Never stop the sequence on a blank.
- **Multiple parts with different dates** — one inquiry, multiple line items,
  per-line dates.
- **Customer terms conflict with our standard terms** — flag it. Do not silently
  accept.

---

## Degradation

Runs on a pasted email and an uploaded PDF with no connector at all.

| Not available | What happens |
|---|---|
| M365 | Accept the RFQ pasted or uploaded. Extraction is unchanged |
| Capability profile | The recommendation is **constraint-free and says so.** It cannot have checked manufacturability against a profile it did not have |
| ERP closed-work-order cost | Score on capability and dates alone, **and say so.** No actual-cost comparable is available |
| Prior quote history | No precedent to compare against. State it rather than reading absence as a new part |

A recommendation that does not name what it could not check reads exactly like
one that checked everything — which is the failure
`../../shared/absent-is-not-zero.md` exists to prevent.

---

## Chain position

**Chain 1, RFQ to quote** — step 1, feeding `data-consolidate` and then
`quote-build`. The front door of the clearest revenue story in the plugin.

**The chain does not run in one sitting.** Steps 1–6 happen on arrival, then it
pauses while the customer's answers are pending — often days, and usually the
longest single stretch in quote turnaround. Treat the inquiry as resumable
state, not one pass: answers re-enter at step 2 and the recommendation
re-scores.

**Metric.** Quote turnaround.

---

## Reference files

| File | Load when |
|---|---|
| `reference/arrival-formats.md` | Steps 1 and 2 — the five formats, multi-attachment handling, and revisions |
| `reference/registers.md` | Step 3 — missing versus ambiguous, and quantity structure |
| `reference/bid-no-bid.md` | Steps 4, 6 and 7 — the constraint check and its hard-disqualifier stop, actual-cost comparables, the provisional recommendation, staleness, and the two stated degradations |
| `../../shared/contracts/intake-form.md` | On emit — the exact shape `quote-build` consumes |
