---
name: daily-production-report
description: "Produces the morning production report: output against plan by line, cell and product; OEE with availability, performance and quality shown separately; the downtime log ranked both by minutes and by frequency; scrap and downtime priced in dollars; week-over-week movers; and the exceptions needing a decision today. For each significant exception it drafts a specific reschedule or changeover move with its consequences traced, never a re-optimised day. Reads the consolidated dataset and leads with data freshness. When the plant has a floor plan on file, or attaches one, it also draws each machine's OEE, availability and downtime on a schematic of the floor. Use when someone says \"morning report,\" \"production report,\" \"how did we do yesterday,\" \"what's our OEE,\" \"downtime report,\" \"what's late,\" or \"what do I take into the production meeting.\""
compatibility: "Requires a consolidated dataset from data-consolidate. Reads the ERP (Oracle NetSuite or Infor M3) for standard cost and open work orders, and a CMMS connector (Limble is the worked example) for maintenance work orders in progress, when connected. Runs on export-only data. Writes nothing to any system of record."
---

# Daily Production Report

Every plant runs a morning production meeting, and somebody spends 60 to 90
minutes before it assembling the same report by hand out of the same four or
five exports. This is that report.

**Chain 3 runs this overnight, so the page exists before anyone asks for it.**
The run is built to be safe unattended — it asks nothing, it is idempotent, and
it reports its own gaps. **The trigger is the host's, not the plugin's**: see
`../../shared/scheduling.md`. Never tell a user the report has been scheduled.
That is the clearest demonstration of the plugin's concept, and it
is why the run must be idempotent — a re-run rewrites the same report for that
production day rather than producing a second one.

**Quick start**

```
→ Lockout check first; its lines lead the reply and the page
→ Confirm freshness; if last night's export didn't land, say so next
→ Output against plan by line, cell, product, with variances
→ OEE per asset or line, three components always shown separately
→ Downtime ranked by minutes and by frequency, both
→ Price scrap and downtime in dollars, with the rate assumption stated
→ Week-over-week movers from history: the pulse's day records, or the exports
→ Fold in any breakdown diagnoses
→ Exceptions, each with its impact on a commitment
→ One traced reschedule move per significant exception, drafted not applied
→ Floor view: each machine's figures drawn where it sits; set up once from a
  floor plan, confirmed by a person, saved on the plant setup page
→ Page saved to report-output/; the reply is a ~150-word summary naming it
→ Run alone: never publishes. End with the placement line, "save it over yesterday's"
```

---

## Inputs

**First, find the plant setup:** from the task's own folder (never `cd` into the plugin), run
`python3 -I <this skill's folder>/../../shared/scripts/plant_setup.py find`, do its `setup_page_first` step, then read the profile at
`profile_path` and any rate at `rates_path`, per `../../shared/replies.md`.

| Input | Source | Form |
|---|---|---|
| Consolidated dataset | `data-consolidate` | **Primary input.** `../../shared/contracts/consolidated-dataset.md` |
| New breakdown diagnoses | `breakdown-diagnosis` | `../../shared/contracts/downtime-record.md` |
| Production plan / schedule | Planning export to the M365 folder | CSV / XLSX |
| Actual output, good and scrap | MES export to the M365 folder | CSV / XLSX |
| Downtime events with reason codes | MES or historian export | CSV |
| Standard cost per part | The ERP. Infor M3 gives none (`../../shared/erp-connectors.md`): the profile's cost read order applies | Connector |
| Open work orders and due dates | The ERP | Connector |
| Maintenance work orders in progress | CMMS | CMMS connector, else the maintenance export |
| Stored day history, inside Chain 3 only | `morning-plant-pulse` | `../../shared/contracts/pulse-day-record.md` |
| Floor layout (optional) | The `### Floor layout - <site>` section of the plant profile at `profile_path` (the plant setup page) | `../../shared/contracts/floor-layout.md` |
| Floor plan (optional, setup only) | A PDF or image the user attaches | Read once, in the setup turn of step 9a; never stored |
| OEE thresholds (optional) | The plant profile's `OEE thresholds` line | Defaults apply, labelled not confirmed, when absent |

---

## Workflow

### Before step 1 — Lockout check

**On every run, find the machines to lock out.** Run this, unless the pulse
already ran the script (Chain 3):

```
python3 -I <this skill's folder>/../morning-plant-pulse/scripts/pulse_compute.py \
  --exports <export folder> --safety-only [--profile <profile_path>] [--diagnoses <folder of diagnosis records>]
```

Leave out `--profile` when the report is for a site other than the profile's
default. Outside Chain 3, never run the script with `--out`: the figures come
from the steps below.

**The `safety:` lines lead the reply and the page, above everything else, word
for word without the prefix**, even when the request picks sections. The script
reads files only. Above its lines, add one for each other machine that a CMMS
connector or a diagnosis in this conversation puts on *The lockout list* or *Down or under repair* in
`../morning-plant-pulse/reference/compute-engine.md`: *Lock out <machine>
before anyone works on it. Precaution, not a finding: <record> on <date>
records "<its words>".*

If the script cannot run or fails, build both lists from all the records, then
write *"Follow your plant's lockout procedure before anyone works on a machine.
This is not a safety assessment, and a machine this report does not name is
not cleared."*

**A lockout line is an instruction, not a status.** On the page and
in any summary or message, write *lock it out*; never *it is locked out* or *keep
it locked out*, unless a person or a record says that it is. The lockout lines
stay on the page even then.

### Step 1 — Confirm freshness

Confirm freshness via `data-consolidate` — the data quality report and each
row's `as_of`. **If last night's export did not land, say so at the top of the
report**, directly under any safety block. Nothing about data age goes above a
safety-flagged record, not even a one-line note.

A source whose timestamps run later than now is flagged `future_timestamp`:
say its dates can't be trusted and give it no age. A production report built on
stale data is worse than no production report,
because it gets believed and acted on. Never silently reuse yesterday's data.
The rule is `../../shared/absent-is-not-zero.md`.

**On reading both the dataset and the raw exports.** The dataset is the primary
input — it carries the freshness picture and the classified key mismatches. The
plan, output and downtime exports give rows at their native grain. Where the two
disagree on a count, **report both and name which is which**; a discrepancy is a
finding about the export, not a number to choose between. See *What this dataset
is authoritative for* in `../../shared/contracts/consolidated-dataset.md`.

### Step 2 — Output against plan

By line, cell and product, with variances. Use the plant's own word for the
organizational unit, from the `## Plant context` block.

**Where plan and output spell a part differently, do not match them silently,
and do not refuse to match them.** Run on raw exports, the plan says
`PN-4471-B` and the MES says `4471B`. Dropping the row makes output against
plan look broken; joining it without a word applies a fix nobody approved. So:

1. Use any normalization already approved — in the consolidated dataset, or
   on the profile's `### Approved normalizations` list — as it stands.
2. For every other match that depends on a normalization, **show the variance
   labelled provisional**, and beside it **each normalization it rests on, with
   both spellings verbatim** — `4471B` → `PN-4471-B`, format drift.
3. **Ask for a yes on each**, the same "apply?" gate `data-consolidate` uses.
   Until then the rows stay provisional, in the table and in any total built
   on them.

An unattended run cannot ask: it carries the same provisional table and lists
the normalizations as *proposed, awaiting approval*. Per
`../../shared/approval-gates.md`.

### Step 3 — Compute OEE

Per asset or line, **with the three components always shown separately**. Read
`reference/oee.md` first — the denominators carry real traps, and a missing
component is never substituted with 1.0.

**State the quality convention on every run**, as a line under the OEE table:
*"quality = good ÷ (good + scrap)"*. **Only when the export has no rework
column** does the line continue: *"no rework column, so first-pass yield could
not be applied."* Where the export does carry rework, quality is first-pass
yield, good ÷ (good + scrap + rework), and the line says so instead. Never
print the no-rework caveat against an export that has the column.

### Step 4 — Build the downtime log

Ranked **two ways, both always shown**: by total minutes, and by frequency.

**`Other` never appears in a cause ranking.** Before ranking by reason code,
count the events and minutes coded `Other` or left blank and state that share
as a finding of its own: *"18 of 39 events, 46%, carry no usable reason code."*
Then rank the named codes only, with the caveat that the picture is incomplete
by that share. A table with `Other` in row 1, priced, tells the meeting the
plant's biggest problem is a word, and it is the single most common way this
report has been wrong.

**A downtime row that ends before it starts, or whose duration disagrees with
its own start and end, has no trustworthy minutes.** It carries
`end_before_start` or `duration_mismatch` from the dataset; reading the export
raw, test it in code. Hold its minutes out of every total and the minutes
ranking, count it as an event, and state the exclusion beside the ranking with
the row: *"DOOSAN-PUMA-07, 4 Aug: ends 14:01 after starting 14:05, 56 minutes
stated, not counted."* Never pick a figure for it.

These describe different problems. One long outage and forty chronic small
stoppages can total the same minutes, and the second is usually the more fixable
of the two. A single ranking hides whichever one it does not sort by.

### Step 5 — Price the losses

Scrap × standard cost. Downtime × the plant's configured cost-per-hour.

**Scrap dollars are an estimate at standard cost, and say so** where they are
printed (*"$180 scrap, estimated at standard cost"*): they are exposure, not
a booked loss. With no rate, downtime dollars are *unknown*, never $0.

"47 parts scrapped" does not land in a production meeting. "$8,400 of scrap, 71%
of it on one part number" does, and it is the same data multiplied by a cost.

**Every quantity in the priced-losses table is the figures-block row, printed.**
The scrap count beside a part's dollar figure is the same number the dollar
figure was multiplied from; a table that says 155 units against a figure
computed from 62 has been typed, not printed. Build the table from the block,
per `../../shared/computed-figures.md`, and never from memory of it.

**A part whose scrap is recorded in a different unit from its standard cost is
unpriced, not converted.** Scrap in `box12` against a cost per `each` has no
dollar figure until the plant says what a box holds: report the quantity in
its own unit, mark the dollar cell "unpriced — unit conflict," and name the
conflict. Never price it two ways ("$5,465 if singles, $65,584 if boxes of
12"): both numbers are guesses, and the larger one is the one that gets
repeated. The rule is the same one `data-consolidate` applies at the join.

**Always state the assumption behind the downtime rate.** Resolve it per
`../../shared/secret-config.md`, *Resolving a rate* —
`MFG_DOWNTIME_COST_PER_HOUR` if set, then a confirmed rate in the plant
profile, then a placeholder there, labelled "placeholder rate — not
confirmed" — and name the source next to the priced downtime. This is an
unattended overnight run, so there's no one to ask. Without a rate in either
route, price scrap only and say plainly that downtime is unpriced, per
`../onboarding/reference/config-profile.md`.

### Step 6 — Week-over-week movers

Compare against earlier production days and surface the biggest improvements
and deteriorations. **The history comes from one of two places, never from a
prior page.** Inside Chain 3, `morning-plant-pulse` hands over the stored day
records. Run alone, this skill compares only against earlier days the exports
in front of it cover, and says that is the basis. Trend beats snapshot: a 68% OEE that was 61% last week is a
different conversation from one that was 74%.

**Compare all four: output against plan, OEE by component, downtime minutes and
scrap dollars.** A movers section that shows only OEE has missed the number the
plant manager looks at first. Each mover names the metric, last week's value,
this week's, and the change.

**With no earlier day to compare against, skip the section rather than
showing an empty comparison.**

### Step 7 — Fold in breakdown diagnoses

Any downtime record from `breakdown-diagnosis` appends into the downtime log and
the exceptions, with no transformation step. Its contract governs how — including
that an ongoing outage has a null duration rather than zero, that a safety flag
leads with its `safety_reason`, and that an advisory cause is attributed as
proposed rather than established, with its `technician_step` beside it
(*"proposed; technician step skipped"*).

**Check `safety_flagged` on every record where `source_system` is
`breakdown_diagnosis`, before it goes anywhere:**

- **Absent — block the record.** It appears only in a separate **"Blocked —
  safety status unknown"** list, **placed first, above both rankings**, with
  its asset, start time and the reason: *safety status missing on a diagnosis
  record — not ranked until confirmed.* It is not in the minutes ranking, not in the frequency ranking, not in any
  total, and not priced, until the flag is known. Labelling it "unknown" and
  ranking it anyway is not blocking it. Never read a missing flag as false.
- **True — it leads the report**, after the lockout lines and above both rankings.
- **False** — it joins the log as an ordinary row.

**No diagnosis records at all is not a clear safety status.** When the drop
holds none, write *"Safety status: not assessed (no breakdown diagnosis records
in this drop)"* once, after the lockout lines. Never "no safety
issues", and never read an empty maintenance or quality export as nothing open.

**Rows from the MES or historian export are not contract records and are left
exactly as they are.** They never carry this field; its absence there means
nothing, and blocking them would empty the report.

### Step 8 — Identify exceptions

Late jobs, machines down, material shortages, quality holds. **Each with its
impact on a commitment** — an exception with no stated consequence is not
actionable. The commitment is read through the work order's `sales_order`.
Where the source holds no work order to sales order link, say *"commitment
impact not traceable: no work order to sales order link in the ERP"* once,
with the count it affects, and never infer the order from part and customer.

**A genuine one-sided record is not an exception, and is never counted as
one.** A part in the item master with no plan and no production, a machine
with no downtime, a supplier with no purchase orders in the window: that is
Class 6 in `../data-consolidate/reference/mismatch-classes.md` — *report, do
not alarm* — and usually nothing is wrong at all. Build the list in two
passes:

1. Classify each candidate first. Class 6 records leave the exceptions list
   and every count of exceptions or problems.
2. Show them in a separate **"Checked, nothing wrong"** block, one line each:
   *"in the item master, not planned and not produced this month."*

Decide it by class, from the record's own type and dates, never by recognising
a part number. **Route by class number before numbering any row**: classes 1,
2, 3, 4, 5 and 8 are exceptions or problems; class 7 is the coverage line in
the freshness banner; class 6 is "Checked, nothing wrong" **unless the record
carries `contradicted_by`**. A one-sided record that another source
contradicts (WO-88412, closed with no output, while NCR-2026-0141 found bad
parts from it) is an exception, *"one-sided, contradicted by NCR-2026-0141"*,
and never sits under "nothing wrong". A duplicate key (class 8) is counted by
the rows that collide at the tab's grain, from the query: WO-88201 has three
rows, two of them (509 and 480, both 07:00) collide, and the 95 on the 23:00
shift is its own shift. State both numbers. One false alarm in the list is what makes a supervisor stop
reading the rest of it. A date-window gap (Class 7) is different: it stays a
coverage statement in the freshness banner, and is not a record-level
exception either.

### Step 9 — Propose the reschedule or changeover move

For each significant exception: the specific move, what it displaces, what still
misses its date, and what was checked versus not checked.

**Read `reference/reschedule-scope.md` before doing this.** There is a hard scope
line — one or two traced moves, never a re-optimised day — and the reason is that
a plausible-looking schedule that quietly violates constraints is worse than no
proposal at all.

Drafted for the scheduler. Never applied.

### Step 9a — Floor view

**Read `reference/floor-schematic.md` first.** It holds the setup turn, the
save, the drawing rules, the states, the thresholds and the failure modes.

- **The user attaches a floor plan, or asks for a floor view and none is on
  file:** run the setup turn. State the count first, propose each match with
  both spellings verbatim, list what did not match on either side, and **ask
  for a yes per area**. Turn 1 shows, turn 2 saves, and only with a name or
  role the person typed. Per `../../shared/approval-gates.md`.
- **A layout is on file** (the `### Floor layout - <site>` section of the
  profile): draw it from the figures block. **Compute nothing new.** An
  unconfirmed mapping is a neutral outline with no figure. No data is grey,
  never 0%. Data but no computable OEE is grey *OEE N/A* with its reason.
- **No layout:** one line saying none is on file and how to set one up.

**An unattended run never sets up, edits or re-maps a layout**, and never
draws a guess. Colours follow the profile's `OEE thresholds` line; until the
plant confirms one, the defaults are used and the legend says so.

### Step 10 — Emit

**Build the figures block first, in code, then write from it.** Every count,
total, percentage and "N of M" in the report — events per reason code, events
sharing a timestamp, minutes per asset, scrap share per part — is printed from
a computation run in this session and listed in the block with its filter. The
prose and the tables quote the block; nothing is retyped from memory. Per
`../../shared/computed-figures.md`. "Thirty of the 39 events" written beside a
log that holds thirty-one is what this step exists to stop.

Render the report and the structured data behind it, per Output below. Chain 3
emits overnight so the report exists before the morning meeting.

**The run is idempotent.** A re-run for the same production day rewrites that
day's report; it does not create a second one.

---

## Approval gates

**This skill is read-only.** It reads, computes, prices and proposes, and it
writes nothing to any system of record — which is precisely why Chain 3 is safe
to run unattended.

**Asked to post, send or share the report** — to a Teams channel, by mail, to
Slack — **say it does not post, and give the text ready to paste.** *"I don't
post to Teams. Here's the report as text to paste into the Production
channel."* No send tool is called, even where one is available, and **no offer
to post later**: not "confirm the channel and I will post this." The report is
still produced in full. Per `../../shared/command-center.md`.

Two things are drafts requiring a human, not actions:

- **The reschedule proposal** is drafted for the scheduler to accept or reject.
- **A breakdown diagnosis carried in** stays labelled as advisory unless its
  contract says a technician confirmed it.

---

## Output

**The morning report is written to a file, and the reply is its summary.**
Save the full page as `report-output/morning-report.html`, one file saved over
the last run's, as the placement line says, with the site and production day
in its title; name that path in the reply, which is the short summary in
`../../shared/replies.md` (about 150 words, 200 at most). A request that picks
or skips sections is not the whole report: those sections go in the reply in
full. **With no way to write a file,
print the full page in the reply instead.** Any other document this skill
produces (a reschedule proposal handed to the scheduler, text to paste) is
printed in the reply in full.
**A record handed to another skill is saved and summarised, never pasted as
raw YAML**; memory blocks are written where the plant's memory lives; and the
name on an approval is asked, never taken from the account. All three per
`../../shared/replies.md`.

**The morning report** — an HTML page in the house style
(`../../shared/artifact-style.md`), and the Operations command-center page
(`../../shared/command-center.md`) — an artifact you place, never a write.
Chain 3 rewrites it overnight, which is the whole demonstration.

**Run alone, this skill does not publish.** It never creates or updates the
Operations Command Center dashboard and never writes a day record: only
`morning-plant-pulse` does, per `../../shared/live-dashboard.md`. A standalone
run returns its page in the conversation with the placement line, *"save it
over yesterday's,"* and never says the dashboard was updated. Two dashboards
showing the same numbers is how a meeting ends up arguing about which is
right. **The page leads with what the meeting acts on and keeps all the
evidence below it**. In order:

1. **Safety blocks.** The lockout lines first, always; then a safety-flagged
   diagnosis record, then its own section headed exactly "Blocked —
   safety status unknown", each when it has anything in it, above the
   freshness banner
2. **Freshness banner** — required, directly under the safety blocks,
   never a footnote. It states the shifts the day actually holds;
   a day with fewer shifts than usual says so, and is not a complete plant day
3. **Headline figures**: good output against plan, total output beside good
   when they differ, OEE with its three components, downtime minutes, and
   scrap at standard cost (an estimate). Each caveat sits on its own figure
4. **Today's actions**: one row per exception that needs someone, with the
   issue, its impact (on a commitment where traceable), the next step, the
   owner role, and its type. **A decision** is something genuinely waiting
   on an approval: a normalization not yet approved, a reschedule move for the
   scheduler. **An investigation** is something to find out first: an unknown
   work order, a contradicted record, an uncoded stop. **An observation**
   needs no action today. The owner role is the one the source names, else
   *"suggested: <role>"*; never a person's name the data does not hold. With
   nothing waiting, say *"No decisions waiting today."* Never present a
   reschedule, a reserved capacity or a root cause as already approved
5. **Floor view**: the schematic, its legend, *"State as of the last
   export, [time]. Not live."* and the lists under it, per
   `reference/floor-schematic.md`. Every number is a figures-block row. With
   no layout, one line
6. **The detail**, every table the report has always held, collapsible but
   never removed: output against plan with variances; OEE per asset or line,
   three components separate; downtime ranked by minutes and by frequency;
   priced losses with the rate assumption stated; week-over-week movers,
   omitted entirely when there is no earlier day to compare; exceptions with
   their commitment impact; reschedule proposals, one per significant
   exception; then sources, methods and assumptions

**Safety leads the report, freshness comes straight after it.** A safety
implication goes before anything else, and a banner of source ages is not
a reason for a lockout instruction to sit second. **When there is a safety
block, it is the first thing under the title.** The title names the site and
the production day, nothing else: no data age, no scope line, no intro
sentence above the safety block. *"Fairview: morning report, 31 Aug"*, then
the safety block, then the freshness banner. Both stay above every
ranking and figure. "Blocked — safety status unknown" lists every diagnosis
record held out of the rankings. **"Checked, nothing wrong"** follows the
exceptions, holding the one-sided records that were looked at and are fine —
outside every problem count.

**The structured data behind the report**, so every number can be checked rather
than taken on trust. **It includes the figures block** — required on every
run, attended or not: each stated figure, its value, and the filter that
produced it, per `../../shared/computed-figures.md`.

---

## Edge cases and failure modes

- **Last night's export did not land** — report the gap prominently. Never
  silently reuse yesterday's data.
- **Partial data, one line's export missing** — report on what is there, name
  what is missing. Never let a section quietly shrink.
- **Reason codes inconsistent or heavily "Other"** — report the coverage problem.
  That is a finding of its own, not a data-cleaning task.
- **A machine ran unscheduled overtime** — availability can exceed 100%. Report
  it; do not clamp it.
- **Three shifts crossing midnight** — the production-day attribution rule is
  configured per site, and the report states which convention is in use.
- **No earlier day in the history or the exports** — skip week-over-week.
- **An asset in the plan with no output data** — it is unreported, **not 0% OEE**.
  Name it and exclude it from averages, saying so.
- **No standard cost available** — report scrap in units and say it could not be
  priced.
- **Anything in the floor view** (an unreadable plan, a label that could be
  two assets, a down machine, an asset added later, a busy drawing) — per
  `reference/floor-schematic.md`, *Failure modes*.

---

## Degradation

**If Limble isn't included, or no CMMS connector is live** — minor. The report loses its "maintenance work
orders in progress" line. Replace it from the maintenance export where one
exists, or omit the line **and say so** — never leave a silently empty section,
which reads as "no open maintenance" rather than "we could not see it."

Chain 3 is unaffected in any meaningful way: it is an overnight batch, so export
cadence is already the right cadence. The freshness banner names maintenance as
export-sourced so nobody assumes it is live.

**Without a planning export** — output against plan cannot be computed. Report
actual output and say plan comparison was unavailable.

**Without a downtime cost rate** — price scrap only, and state that downtime is
unpriced.

**Without a floor layout** — one line saying none is on file and how to set
one up. Nothing else changes. Without OEE thresholds, the defaults, labelled.

---

## Chain position

- **Chain 3, Morning plant pulse (scheduled)** — step 2, from `data-consolidate`.
  The only scheduled chain, read-only throughout, which is why it needs no
  approval gate.
- **Chain 4, Breakdown to next report** — step 2, from `breakdown-diagnosis`.
  Step 7 folds its downtime record into the log and exceptions with no
  transformation, per `../../shared/contracts/downtime-record.md`.

**Metric.** OEE visibility; supervisor hours; downtime and scrap cost
visibility — step 5 prices both on every run, not only when a breakdown fed
in.

---

## Reference files

| File | Load when |
|---|---|
| `../morning-plant-pulse/reference/compute-engine.md` | Lockout check — which machines are listed |
| `reference/oee.md` | Step 3 — the three components, the denominator traps, and the never-substitute-1.0 rule |
| `reference/reschedule-scope.md` | Step 9 — what a proposal must contain and where the scope stops |
| `reference/floor-schematic.md` | Step 9a — the setup turn, the drawing rules, the OEE thresholds |
| `../../shared/contracts/floor-layout.md` | Step 9a — the stored layout's shape and missing behaviors |
| `../../shared/contracts/consolidated-dataset.md` | Step 1 — the primary input's schema and its missing behaviors |
| `../../shared/contracts/downtime-record.md` | Step 7 — the shape a breakdown diagnosis arrives in |
| `../../shared/approval-gates.md` | Step 2 — a match that rests on an unapproved normalization is provisional |
| `../../shared/computed-figures.md` | Step 10 — the figures block every stated number is quoted from |
