---
name: morning-plant-pulse
description: "Runs the overnight chain that has the morning production report waiting before anyone asks for it: joins last night's planning, production and maintenance exports, flags the mismatched keys, then computes output against plan, OEE with its three components, downtime ranked two ways, priced losses and the exceptions needing a decision. Stores a record per production day and keeps one Operations Command Center dashboard per site up to date, with a 14 and 30 day trend. Safe to run unattended. Use when someone says \"run the morning pulse,\" \"do the overnight report,\" \"morning plant pulse,\" \"update the operations dashboard,\" or schedules the daily production run."
compatibility: "Requires none. Chains data-consolidate and daily-production-report, then publishes the site's Operations Command Center dashboard to the Claude artifact store where the artifact tools exist, else offers the page in the conversation. Reads M365 exports, NetSuite or Infor M3, and a CMMS connector where connected; runs on the export folder alone. Writes to no system of record, so it is safe to schedule. Asks nothing, is idempotent, reports its own gaps."
---

# Morning Plant Pulse

Chain 3. `data-consolidate` → `daily-production-report` → publish.

**The only scheduled chain, and the only one with no approval gate.** Those two
facts are the same fact: it reads, it produces a page, and it writes to no
system of record. The dashboard it publishes lives in the user's own Claude
artifact store, which is not a system of record either. That is precisely why
it is safe to run unattended, and why no other chain in this build should ever
be scheduled.

The page is rebuilt overnight so it exists before the morning meeting. A
supervisor otherwise spends sixty to ninety minutes assembling it by hand out
of the same four or five exports. **The first run creates one dashboard per
site; every later run updates that same dashboard**, so nobody has to save
over yesterday's page.

**Quick start**

```
→ Join last night's exports; flag mismatched keys by class
→ Compute output vs plan, OEE with its three components shown separately
→ Downtime ranked BOTH ways: by minutes and by frequency
→ Price the losses. Week-over-week movers come from the stored day records
→ Write the day record, keyed <site>_<YYYY-MM-DD>. Missing export? data_complete: false
→ Find the dashboard: stored URL, then exact title. Neither? Create it
→ Say "updated" ONLY when the publish returned a URL in this run
→ Can't publish? Page saved to pulse-output/ + "the dashboard was not updated"
→ Reply: ~150-word summary naming the page; full page in the reply only if nothing could be written
→ Export did not land? STILL RUN. Gap at the top, gap in the trend, never a zero
→ Ask nothing. There is nobody there at 4am
→ Idempotent: a re-run overwrites that day's record on the same dashboard
```

---

## Inputs

**First, find the plant setup:** from the task's own folder (never `cd` into the plugin), run
`python3 -I <this skill's folder>/../../shared/scripts/plant_setup.py find`, do its `setup_page_first` step, then read the profile at
`profile_path` and any rate at `rates_path`, per `../../shared/replies.md`.

| Input | Source | Form |
|---|---|---|
| Planning, production and maintenance exports | The M365 export folder | CSV/XLSX |
| Standard cost, open work orders | The ERP (NetSuite or Infor M3) | Connector |
| Maintenance work orders in progress | CMMS | CMMS connector, else the maintenance export |
| Stored day records, for the trend and week-over-week | The dashboard's own `pulse_days` collection | `ArtifactData` `query`, per `../../shared/contracts/pulse-day-record.md` |
| The dashboard's URL | The `## Dashboards` line on the Open work page, then an exact-title lookup | Open work page, `Artifact` `list` |
| Source clocks, shift pattern, day boundary | `## Plant context` | Config |

---

## The three steps

**First, run the compute engine.** Steps 1 and 2 are done in code that ships
with this skill, so every run computes the same numbers the same way:

```
python3 -I <this skill's folder>/scripts/pulse_compute.py --exports <export folder> \
  --out pulse-output [--day YYYY-MM-DD] [--profile <profile_path>] [--rates <rates_path>]
```

It applies the ladder, the eight classes and the integrity flags of
`data-consolidate`, and the OEE, ranking, pricing and exception rules of
`daily-production-report`, and writes `figures.csv` (the figures block, one row
per number with its filter), `pulse_model.json` (everything the page shows,
already computed) and `day_records.json` (one day record per covered day).
**Build the page from `pulse_model.json` and quote `figures.csv`. Never
recompute, retype or round a number it holds.** The judgment stays yours: the
wording, which exceptions are significant, the reschedule move, the publish.
What each key holds is `reference/compute-engine.md`. **If the engine cannot
run** (no code execution) **or exits non-zero**, do steps 1 and 2 as written
below and say which happened; never mix the two.

**The `safety:` lines the engine prints lead the reply and the page, word for
word without the prefix, on every run**, even when a check fails or the short
page is not written. Add a line in the same form for a machine seen seized,
down or under repair only through a CMMS connector. If the engine printed
none, name each machine whose records say so, then write *"Follow your
plant's lockout procedure before anyone works on a machine. This is not a
safety assessment, and a machine this report does not name is not cleared."*

**A lockout line is an instruction, not a status.** On the page and
in any summary or message, write *lock it out*; never *it is locked out* or *keep
it locked out*, unless a person or a record says that it is. The lockout lines
stay on the page even then.

**1. Join the exports** through `data-consolidate`, on the records the plant
already has, with mismatched keys flagged by class.

**2. Compute the report** through `daily-production-report`: output against
plan, equipment losses ranked by minutes and by frequency, priced in dollars,
and the exceptions that need a decision today. **Week-over-week movers come
from the stored day records**, read at the start of step 3 before the page is
built, never from a prior page. The pulse hands that history to step 6 of
`daily-production-report`.

**3. Publish the dashboard.** Per `../../shared/live-dashboard.md`, which names
every tool call. In order:

1. **Find the dashboard.** The `## Dashboards` line on the Open work page first; then
   `Artifact` `list` for the exact title *"<Site>: Operations Command
   Center"*; only when both find nothing does this run create it. A scheduled
   run starts with no memory of earlier runs, so it looks every time.
2. **Build the day record** for the production day, every field, per
   `../../shared/contracts/pulse-day-record.md`, keyed `<site>_<YYYY-MM-DD>`.
   A missing export makes it `data_complete: false` with the gap named. Its
   metrics are null, never zero.
3. **Existing dashboard:** `read` it, `query` `pulse_days`, `set` the day
   record, compute the trend from the stored records in code, then publish to
   the same `url`. **First run:** back-fill (below), publish with
   `capabilities: {db: {}}` and the fixed title, `batch` the records against
   the new URL, write the URL to the `## Dashboards` line on the Open work
   page, then `open` the dashboard so it is what the person sees.
4. **Render the short Operations page,** after the publish so it can link
   to the dashboard: `python3 -I <this skill's folder>/scripts/render_short.py
   --out pulse-output [--full-page-url <url>]`. It writes
   `operations-short-<site>-<day>.html` beside the figures and checks itself;
   on a failed check it writes nothing, and the reply says so. It is a
   separate page from the dashboard and never replaces it. Per
   `reference/short-page.md`.
5. **Report it,** as the last line of the run: *"Updated **Fairview:
   Operations Command Center**, `<url>`. Private to you until you share it."*
   Or the fallback: the page saved as
   `pulse-output/operations-<site>-<day>.html` (in the reply only when no
   file can be written), its placement line, and
   *"The dashboard was not updated: [reason]."*

**Say "updated" only when the publish returned a URL in this run.** Never
"shared," never "scheduled," never "posted." The dashboard is private until
the user shares it, and the pulse never shares it. A run that says "updated"
without a URL from this run has told the meeting to trust a page nobody
rebuilt.

**Only the pulse publishes the Operations dashboard.** `daily-production-report`
run alone, and Chain 4, keep offering their page in the conversation. Two
dashboards showing the same numbers is how a meeting ends up arguing about
which one is right.

**Back-fill on the first run only.** When the exports cover several production
days, the run that creates the dashboard writes a record for every day the
planning, production and downtime exports fully cover, so the trend opens with
history. A day they only partly cover is written `data_complete: false`, so it
shows as a gap rather than as a bad day. Later runs write their own day.

What the page holds, panel by panel, is `reference/operations-dashboard.md`.

---

## What "safe to run unattended" actually requires

Three properties. Each is a real constraint, not a nicety.

**It asks nobody anything.** There is no one at 4am to answer. Where an
attended run would ask which date range or which of several exports to use, the
unattended run takes the production-day range from the `## Plant context` block
and **says which it used**. **With no Plant context at all**, it uses the latest
complete production day present in the exports, says so in the freshness
banner, and lists *no plant profile* among the gaps. It never blocks on the
missing profile, and never picks today's date, which has no data. A run that blocks on a question produces nothing,
and nothing is worse than a partial report, because the gap is only discovered
at the meeting. The publish step asks nothing either: where two artifacts carry
the exact title, it uses the stored URL's, or the most recently updated, and
names both.

**Asking nobody does not mean deciding for them.** Where plan and output spell
a part differently, the unattended run neither drops the row nor joins it
silently. It shows the variance **labelled provisional**, shows both spellings
verbatim, and lists each normalization it relied on as **proposed, awaiting
approval**, for whoever reads the page to accept or reject. Normalizations on
the profile's `### Approved normalizations` list are used as they stand; each
overnight run rebuilds the dataset, so that list is what carries a yes from one
night to the next. This is
not a gate — nothing is applied and nothing is written — and the rule is
`../../shared/approval-gates.md`, *When nobody is there to ask*.

**A list of data problems holds problems, and it is built by class number.**
Take the classified mismatches from step 1 and route each class before any
row is numbered:

| Class | Where it goes |
|---|---|
| 1 orphan, 2 format drift, 3 leading zeros, 4 revision suffix, 5 case and whitespace, 8 duplicate key | The numbered **Data problems** table, and its count |
| 7 date window | The coverage line in the freshness banner. Not a numbered row |
| 6 genuine one-sided record | **"Checked, nothing wrong"**, a separate block after the table. Never a row number, never in the count |
| 6 with `contradicted_by` set | The numbered **Data problems** table, as *one-sided, contradicted by* the named record, and its count. Never "Checked, nothing wrong" |

A record decides its class from its own type and dates, never from a part
number someone recognises. A Class 6 record that appears in the table *and*
in the recap has still been counted as a problem; it appears in the recap
only. **A duplicate key is counted by the rows that collide at the tab's
grain, from the query** (work order, shift and production day): if WO-88201
has three rows, and two of them (509 and 480 good, both 07:00)
are the duplicate; the 95 on the 23:00 shift is its own shift. Say both
numbers, and the figures block shows the filter. And a downtime record
from `breakdown-diagnosis` with no `safety_flagged` is **blocked**: listed
first under "Blocked — safety status unknown," held out of both rankings, the totals
and the pricing. MES and historian rows are untouched. Both rules are
`../daily-production-report/SKILL.md`, steps 7 and 8. The day record carries
the same split: `data_problems_count` is the table's count, and a blocked
record is outside every downtime figure stored.

**It is idempotent.** A re-run for the same production day overwrites that
day's record by key and updates the same dashboard, rather than adding a
second record or creating a second page. Somebody will re-run it, after a late
export lands or because the first run was mistrusted, and two reports for one
day is worse than one because the meeting then argues about which is right.

**It reports gaps rather than failing on them.** If last night's export did not
land, the run still completes and says so at the top. A missing export is a
finding, not an exception. Silence, stale data and a crashed run all read the
same way to a supervisor at 6am: nothing to look at. A publish that fails is a
gap of the same kind: the run falls back and says so.

---

## Approval gates

**None, by design.** This chain is read-only and writes to no system of record.
That is the whole reason it can be scheduled.

Anything that would need a gate does not belong in this chain. The reschedule
proposals it produces are drafted for the scheduler and **never applied**.

**Publishing the dashboard is not a gate.** It writes to the user's own
artifact store, not to M365 or any system of record, and the page is private
until the user shares it. The `## Dashboards` line on the Open work page is
written without a gate for the same reason; never say the page was saved
unless `saved` returned ok in this run. The `## Plant context` block is never touched by
this chain: changing it takes two turns and an approval nobody is there to
give.

---

## Scheduling

**The plugin does not schedule itself.** It provides a run that is safe to
execute unattended; the host provides the trigger. Read
`../../shared/scheduling.md`.

Never tell a user the report has been scheduled. Describing the run as
overnight is accurate; claiming to have scheduled it is not.

**Whether an unattended, scheduled session can publish is unverified.** The
run checks for the `Artifact` and `ArtifactData` tools every time and falls
back when they are absent. It never claims a scheduled run published.

---

## Output

**The reply is a summary of about 150 words; the full page is on the
dashboard or in a file**. When the publish did not
return a URL, save the full page as `pulse-output/operations-<site>-<YYYY-MM-DD>.html`
and name that path. The summary is the one in `../../shared/replies.md`
(200 words at most), plus one line per day record: its key, `data_complete`,
the gap if any, and whether it was stored. A request that picks or skips
sections is not the whole report: those sections go in the reply in full. **With no way to write a file and no publish, print
the full page in the reply instead.**
**A record handed to another skill is saved and summarised, never pasted as
raw YAML**; memory blocks are written where the plant's memory lives; and the
name on an approval is asked, never taken from the account. All three per
`../../shared/replies.md`.

**The Operations Command Center dashboard** — *"<Site>: Operations Command
Center"*, one per site, created on the first run and updated in place after
that, per `../../shared/live-dashboard.md` and
`reference/operations-dashboard.md`. Its header reads *Updated [timestamp] ·
data as of [timestamp]*. Two panels:

- **Today:** the `safety:` lines and any safety-flagged diagnosis record first, then the freshness
  banner, never a footnote, then today's actions (issue, impact, next step,
  owner role, and whether it is a decision, an investigation or an
  observation, per step 4 of the report order in
  `../daily-production-report/SKILL.md`), then output against plan, OEE with its three components shown separately, downtime ranked both
  ways, priced losses, exceptions with a traced reschedule move per
  significant exception, "Blocked — safety status unknown," the numbered
  data-problems table with its count, and "Checked, nothing wrong" outside
  that count.
- **Trend:** OEE and its three components, output against plan, and downtime
  minutes for the last 14 and 30 days, and the week-over-week movers, all
  from the stored day records. A day with no data is a gap, never a zero.
  With no history yet, the panel says so and week-over-week is skipped.

Plus the structured dataset behind it so the numbers can be checked —
**including the figures block**, which matters most here because nobody is
watching the run. Every count in the page, and every count in any list of data
problems, is printed from a computation and listed with its filter, and the
page quotes the block. Every trend point is in the block too, with the records
it came from. A problem count that does not equal the problems listed under it
is the defect to look for. Per `../../shared/computed-figures.md`.

**The day record(s)** — per `../../shared/contracts/pulse-day-record.md`, on
every run, stored or not: one line each in the reply (key, `data_complete`,
the gap, stored or *computed, not stored*), and the field and value table of
`../../shared/replies.md` on the page.

**The short Operations page** — a file, never pasted into the reply. Name
its path and give its decisions, one line each, above the last line. With no
code execution there is no short page; say so in one line.

**The last line** — the dashboard line with its URL; or, when the dashboard
could not be published, the page in the conversation, its placement line
(*"save it over yesterday's"*), and *"The dashboard was not updated:
[reason]."* Read `../../shared/command-center.md`.

---

## Edge cases and failure modes

- **Last night's export did not land** — run anyway, and report the gap
  prominently. Never silently reuse yesterday's data. The day is stored
  `data_complete: false`, and the trend shows a gap, never a zero.
- **Partial data, one line's export missing** — report on what is there and
  name what is missing.
- **A re-run for a day already reported** — overwrite that day's record and
  update the same dashboard. Never a second record, never a second page.
- **A late export lands after the run** — a re-run for that day overwrites its
  `data_complete: false` record with the complete one.
- **First run, no stored history** — back-fill what the exports fully cover.
  With nothing to back-fill, the trend panel says there is no history yet and
  week-over-week is skipped rather than shown empty.
- **The dashboard was renamed** — the title lookup cannot find it, so a new one
  is created. Say so, per `../../shared/live-dashboard.md`.
- **The publish fails or the tools are absent** — fall back: page in the
  conversation, placement line, "the dashboard was not updated." The run
  never stalls on it.
- **Reason codes heavily "Other"** — that coverage problem is a finding of its
  own, not something to smooth over.

---

## Degradation

| Not available | What happens |
|---|---|
| The export folder | Run connector-only and name every tab that could not be built. Never treat a missing tab as empty |
| The downtime cost-per-hour | Price scrap only, and say downtime is unpriced |
| Stored day records | Skip week-over-week; the trend panel says there is no history yet |
| The `Artifact` or `ArtifactData` tools, including on an unattended run | The page in the conversation, its placement line, and "the dashboard was not updated." The day record is still in the structured output, marked not stored. Never "updated," "scheduled" or "shared" |
| The Open work page can't be written, for the `## Dashboards` line | Find the dashboard by exact title, report the URL, and say the link was not saved |
| A CMMS connector (Limble or any other) | See below |

**If Limble isn't included, or no CMMS connector is live** — negligible for this chain. It is an overnight
batch, so an export cadence is already the correct cadence: the maintenance
rows simply arrive in the same scheduled drop as production and planning. The
freshness banner must name maintenance as an export-sourced input so nobody
assumes it is live.

---

## Chain position

**This is Chain 3 itself.** Members: `data-consolidate`,
`daily-production-report`, then this skill's own publish step.

**Metric.** OEE visibility and supervisor hours, both owned by
`daily-production-report`. The scheduled delivery is what earns the supervisor
hours: the report exists before anyone builds it by hand.

---

## Reference files

| File | Load when |
|---|---|
| `reference/compute-engine.md` | Before building the page: what `pulse_model.json` holds and how each part is labelled |
| `reference/short-page.md` | Step 3.4 — the short Operations page: what it holds, and how it differs from the dashboard |
| `../data-consolidate/SKILL.md` | Step 1 — the join and the eight mismatch classes, when the engine cannot run |
| `../daily-production-report/SKILL.md` | Step 2 — OEE, the rankings, the reschedule scope boundary |
| `../../shared/live-dashboard.md` | Step 3 — finding, creating and updating the dashboard, the tool calls, the fallback |
| `../../shared/contracts/pulse-day-record.md` | Step 3 — every field of the day record, and the gap rule |
| `reference/operations-dashboard.md` | Step 3 — the Today and Trend panels |
| `../../shared/scheduling.md` | Before claiming anything about the trigger |
| `../../shared/command-center.md` | The Operations page, and when "updated" may be said |
| `../../shared/computed-figures.md` | Before emitting — the figures block |
| `../../shared/approval-gates.md` | When a match rests on a normalization nobody has approved |
