# The Operations Command Center — what each panel holds

Loaded at step 3. The mechanism (finding the dashboard, the tool calls, the
fallback) is `../../../shared/live-dashboard.md`. This file is only the page.
House style is `../../../shared/artifact-style.md`; components named below are
defined there.

**The page is static.** Every number is computed in code during the run and
written into the HTML. The page never reads the database when someone opens
it, so it works for anyone it is shared with and the figures block covers
every number on it.

---

## Header

```
<Site>: Operations Command Center
Fairview Plant · Updated Sep 1, 2026 04:12 · data as of Sep 1, 2026 03:52
Production day: Aug 31, 2026 · day starts 07:00
```

"Updated" is the publish time of this run. On a fallback page, offered in the
conversation, the same line says "Generated." The production day and the
day-boundary convention are always on the page, because the third shift
crossing midnight changes which day a number belongs to.

---

## Panel 1 — Today

In this order, the same order as the morning report in
`../../daily-production-report/SKILL.md`; the dashboard is where it now lives.

1. **The engine's `safety:` lines** (`lockout` in `compute-engine.md`), then
   **safety-flagged diagnosis records**, when any, above everything else,
   the freshness banner included.
2. **"Blocked — safety status unknown"**, when any: each record held out of
   both rankings, the totals and the pricing, with its asset, start time and
   the reason.
3. **Freshness banner.** Directly under any safety block, and first when
   there is none; never a footnote. A missing or stale export is the banner's
   first row, with a `--critical` or `--warn` pill. A day stored
   `data_complete: false` says so here in one sentence: *"Downtime export did
   not land. Availability, OEE and downtime are not computed for Aug 31."*
4. **Today's actions**: issue, impact, next step, owner role, and whether
   it is a decision (waiting on an approval), an investigation or an
   observation, per step 4 of the report order. *"No decisions waiting
   today"* when none is.
5. **Output against plan**, by line, cell and product, with variances.
   Provisional rows marked, with the proposed normalizations listed.
6. **OEE** per asset or line, three components in separate columns, and the
   quality-convention line under the table.
7. **Downtime**, ranked by minutes and by frequency, both. The `Other` share
   stated as its own finding, never ranked.
8. **Priced losses**, with the rate source named and every unpriced quantity
   listed with its reason.
9. **Exceptions**, each with its commitment impact, and one traced reschedule
   move per significant exception, drafted, never applied.
10. **Data problems**, a numbered table with its count: classes 1 to 5 and 8
   only, two or three example rows per finding.
11. **"Checked, nothing wrong"**, after the table, outside its count: Class 6
    records, one line each.

---

## Panel 2 — Trend

Drawn from the `pulse_days` records, never from a prior page.

**Series, each over the last 14 and the last 30 production days:**

- OEE, and availability, performance and quality as separate lines
- Output against plan, one series per unit of measure, never summed across
  units
- Downtime minutes, ranked records only

**Charts are inline SVG built in code**, with the numbers baked in, using the
house tokens: `--accent` for the measured series, `--line` for gridlines,
`--warn` for a partial day's marker. A table under each chart lists the same
values, because a chart cannot be checked against the figures block and a
table can.

**A gap is drawn as a gap.** A day with no record, a record with
`data_complete: false`, or a null metric breaks the line there. It is never
plotted as zero and never interpolated across. The table cell reads *not
computed* or *no run for this day*, with the reason from the record's `gaps`.

**Week-over-week movers.** The seven production days ending on the report day
against the seven before, from `data_complete` records only, for all four:
output against plan, OEE by component, downtime minutes and scrap dollars.
Each mover names the metric, last week's value, this week's and the change,
and says how many days of seven each side rests on (*"5 of 7 days"*). When
the earlier window has no complete record, skip the section and say why.

**No stored history yet**, and nothing to back-fill: the panel says *"First
run: no stored history yet. The trend starts with tomorrow's run."* and holds
no empty chart.

**On a fallback run** the trend cannot read stored records. Where the exports
themselves cover earlier days, the panel may be built from them in this run,
labelled *"from this run's exports, not stored history"*; otherwise it says
the trend is unavailable because the dashboard could not be read.

---

## Footer

```
Generated by morning-plant-pulse — Manufacturing · <N> production days stored
```

The stored-day count is printed from the `query`, and sits in the figures
block with the rest.
