# The short Operations page

Loaded at step 3.4. The page is rendered by `../scripts/render_short.py`
from the engine's output in the same run; you run it and report it, you do not
write it.

**It is a second page, not a replacement.** The Operations Command Center
dashboard (`operations-dashboard.md`) stays exactly as it is: one per site,
updated in place, trend panel and all. The short page is one HTML file per
production day, `operations-short-<site>-<day>.html`, written beside the
figures. Its footer says so: *"The full Operations page is separate; keep
both."* It never tells anyone to save over the full page.

---

## What is on it, in order

1. **Header**: site, production day, generated time, *"Generated from the
   morning-plant-pulse run of <date>. Read-only, nothing written to any
   system."*
2. **Safety**, always: each machine to lock out, each diagnosis record that
   is safety-flagged or blocked for a missing flag, why a seized machine may
   be missing, and the standing lockout line (`lockout` in
   `compute-engine.md`). Above the freshness line, as on the full page: the safety
   rule in `../../daily-production-report/SKILL.md`, step 7, outranks every
   other ordering rule.
3. **Freshness line**: one line, not a table, unless sources disagree. With
   no plant profile it ends *"Times are plant local, assumed <zone>; no plant
   profile."*
   When the day holds fewer shifts than most days it says *"Not a complete
   plant day: …"* with the shifts that are in.
4. **Today's decisions**: three at most, in this order: export failure, the
   machine decision for the worst asset by downtime month to date, a customer
   quality hold, then anything else by what is at stake. One line after them
   names the fixes still waiting and links to the full page.
   - **The machine decision** is four sentences at most: *"Safety status: not
     assessed"* whenever there is no diagnosis since the last failure; the actions; one evidence
     line; and, only with lockout advice, *"Precaution, not a finding: …"*.
   - **Lockout** appears here when the asset is on the lockout list or under repair, or when
     its records show a repeat failure or a seizure and it has not been
     diagnosed since.
5. **Exceptions**, the whole data window, one card each.
6. **Day / Week / Month**, controlling Output, Downtime, and Scrap, cost and
   quality only. Week is Monday to Sunday around the selected day; Month is
   the 1st through the selected day, marked *Partial month* until the last
   day. Clicking a day in any breakdown opens that day.
7. **What this report can't show yet**: exactly three items.
8. **Data problems**, collapsed, last: waiting on a decision, other gaps, run
   assumptions, part-number normalizations, *Mismatched records · N*
   (classes 1–5 and 8 only), integrity flags, checked, nothing wrong.
9. **Footer**: where the figures live, with row counts, and the placement line.

## The checks it runs before writing anything

No new numbers (each printed number is a figures row, and the page carries
the row id); no draft wording; the assumed zone named when there is no
profile; the safety label, the lockout trigger and the four-sentence cap; the
decision order; the Month view on the last day equal to the full page's month;
the Provisional label in every view a normalization touched. Any failure: no
page, and the reply says the short page was not written and why.

## A stop whose duration disagrees with its timestamps

This page holds those minutes out, as the full page does
(`../../daily-production-report/SKILL.md`, step 4), so the Month view always
equals the full page. The conflict is listed on the stop's row and under each
table.
