---
name: quote-build
description: "Produces the make-to-order quote from the intake form, comparable prior jobs and cost history, with every number traced to where it came from — material at the price actually paid on a named purchase order, machine hours per operation from a labelled ladder (current routing, closed-job actuals, the confirmed design, first principles) with setup and run kept apart, setup re-amortized at each quantity break, and margin on its own line. Checks the promised date against real shop load before committing to it. Revises in place when a customer counters, preserving what changed and why. Use when someone says \"build the quote,\" \"price this job,\" \"what should we charge,\" \"quote this RFQ,\" or \"the customer came back on price.\""
compatibility: "Requires none. Reads NetSuite or Infor M3 (or any ERP mapped into the dataset) for standard cost, actual cost on closed work orders and purchase prices, Microsoft 365 for prior quotes and templates, a planning export for shop load, and Autodesk Fusion for CAM-derived hours where connected. Runs on the intake form and pasted cost figures with no connector. Reads rates from an MFG_* variable or the plant profile, never asking each run. The quote uses the plant's own template."
---

# Quote Build

Pricing a make-to-order job means building up a cost and then applying
commercial judgment. Every job is priced fresh, which is why quoting is skilled,
slow, expert work — and why the estimator is usually the bottleneck.

**The cost basis is shown, always.** A quote that says *$14,720* is useless. One
that says *$14,720, of which $6,100 is material at the price we paid on PO-8841
in June, plus 8% scrap* is defensible.

**Quick start**

```
→ Load the intake form. Lines with no quantity or no material are skipped; quote the rest and list what's blocked
→ Find comparables; show what made each one comparable AND how this job differs
→ Flag capability BEFORE pricing. Then hours per op from the ladder: routing → actuals → confirmed design → first principles
→ Setup and run separate at every rung. A superseded routing is shown, never priced. probable_standard never outranks rung 3
→ Build up the cost: material, labor, machine, setup, outside processing, tooling
→ Resolve rates: MFG_* variable, then the plant profile. Never asked in the run, never invented
→ Re-amortize setup at every quantity break
→ Margin on its own line. Never buried
→ Check the promised date against real shop load. Never quote a date blind
→ Assemble the customer quote AND the internal cost-basis sheet. No hours, ranges, rates, paths or basis labels in the customer's
→ On a counter: revise in place with a change record. Never a second quote, never reopen CAD
```

---

## Inputs

**First, find the plant setup:** from the task's own folder (never `cd` into the plugin), run
`python3 -I <this skill's folder>/../../shared/scripts/plant_setup.py find`, do its `setup_page_first` step, then read the profile at
`profile_path` and any rate at `rates_path`, per `../../shared/replies.md`.

| Input | Source | Form |
|---|---|---|
| The intake form | `customer-inquiry-intake` | `../../shared/contracts/intake-form.md` |
| Consolidated dataset, including `routings` and `operation_actuals` (v4) | `data-consolidate` | `../../shared/contracts/consolidated-dataset.md` |
| Geometry estimate, per line | `rfq-to-quote` step 7, or typed by the estimator | `../../shared/contracts/geometry-estimate.md` |
| Machine classes, cutting data, variance threshold | `### Machining data` in the `## Plant context` block | Config |
| Standard cost and item master | The ERP (NetSuite or Infor M3), each cost read from the field the profile's cost map names (`../onboarding/reference/erp-scope.md`); a field equal to the sell price is never a cost. Infor M3 gives no standard cost: last purchase price first, per `../../shared/erp-connectors.md` | Connector |
| Actual cost on prior jobs | `production_work_orders` actual-cost columns in the dataset (v6): NetSuite closed work orders, Infor M3 work order operations, or any ERP `custom-connector` mapped | Dataset |
| Recent material purchase prices | ERP purchase orders | Connector |
| Awarded supplier bid for an outside process, with its selection record | `supplier-quote-request`, when this quote started the sourcing event | `../../shared/contracts/supplier-bid.md` |
| Prior quotes for this customer or part | M365 documents, NetSuite. Infor M3: documents only | Documents and connector |
| Labor, burden and margin rates | `MFG_*` variable, else the plant profile — see below | Config |
| Shop schedule and load | Planning export to the M365 folder | CSV/XLSX |

**Rates are resolved, not asked for each run**, in the order
`../../shared/secret-config.md`, *Resolving a rate*, sets, and no other:

1. `MFG_LABOR_RATE`, `MFG_BURDEN_RATE`, `MFG_MARGIN_RULES`, checked by name,
   never printed. These win; a stored value for the same rate is **never
   printed anywhere**, only named as also held.
2. A **confirmed** rate in the `## Plant rates` file at `rates_path` (an older
   profile: its `### Commercial rates`). Price on it with no label.
3. A **placeholder** in the same place. Price on it and label it, below.
4. Nothing. **Block the lines it feeds**, named; the rest is still produced.

Shown on the internal cost-basis sheet, never on the customer-facing quote.

**A rate typed into this run is not used**: say it is not on file, do not
repeat the number, and offer `onboarding`'s "update our labour rate", which
saves it with a name and date for every quote after this one.

---

## Workflow

### Step 1 — Load the intake form

**Refuse to proceed on line items with no quantity or no material.** Quote the
rest and list what is blocked and why.

A 40-line RFQ with one underspecified item produces 39 prices and one question,
not silence.

**Read the commercial terms** — payment, freight, packaging, liability. Where
the intake form states one, carry it into the quote as given. Where one is
null, quote against the plant's standard for that term, name the assumption on
the exclusions list, and keep the missing-register row — do not fill it in
silently. Where `customer-inquiry-intake` flagged a stated term as clashing
with the plant's standard, carry that flag onto the exclusions list too; it
does not resolve itself by arriving here.

**Block on missing provenance.** Where `field_sources` is absent from the
intake form, block — without provenance the estimator cannot verify a number
against the package, and a quote built on an unsourced field is a quote no
one can defend.

**Where `quantities` has only one entry but the customer's ambiguous register
shows breaks were requested**, quote what is there and state plainly that the
breaks were not captured — never invent the missing quantity points.

**Where `ambiguous_register` carries an entry on a field the quote depends
on**, quote against one value, name which, and state the other explicitly
rather than silently picking one — the same discipline the intake form itself
applies to a customer's conflicting statements.

**Where `recommendation` is `no_bid`**, it is a recommendation, not a
decision. Proceed only if the estimator says to, and say so in the quote's
assumptions when you do.

**Check `bid_decision_state`, and each line's `line_bid_decision`, never context.**
`declined` blocks the inquiry, or that line, listed as not quoted by the
estimator's decision; reopening is a new decision. `draft`, or a set
`bid_decision_reset`, means no ruling covers it: quote only if told to in the
run, and record on the quote that it proceeded on an unconfirmed recommendation.

**`inquiry_state` is a different axis, and reading it as a decision is the
error to avoid.** `superseded` blocks — a later revision exists, quote that one.
`stale` does **not** block and never means declined: it means the customer went
quiet on open questions. Quote with exclusions naming those questions, or do not
quote — but never treat the silence as a no.

**Where `recommendation_provisional` is true**, answers were still outstanding
when this was scored. Quote if the estimator says to, and carry the outstanding
questions onto the assumptions list — they are precisely what the price rests
on. Where `hard_disqualifier_stopped` is true, the plant cannot build this as
specified: quote only on an explicit override, with the disqualifying constraint
on the exclusions list.

**Read the geometry estimate's `approval.status` the same way.** `confirmed`
means the estimator passed Gate 3 on this model, tolerance reading and
operation list. **`draft` is unconfirmed: no hours derived from it reach a
quote** unless the estimator says so in this run — then the internal sheet
records who said so and that the model was unconfirmed. A
`drawing_revision_priced_to` that differs from the intake line's `revision`
blocks: that estimate is another part.

**In Chain 1, a line with no geometry estimate needs Gate 3 too.** Where
`rfq-to-quote` is running, or an intake form was loaded (saved earlier or not, whatever its bid decision), and no
Gate 3 entry names this line at this revision, show the line's operation list and tolerance reading and stop for the
estimator's yes, with no hours or price computed for that line in that turn. A yes to the bid is not this yes. Record the yes in `gates_passed`;
where the line has no revision, use the routing's. An explicit override is recorded as above.
A price counter on a quote already released does not ask again.

### Step 2 — Find comparables

Prior jobs for the same part number first, then similar parts by material,
process and size.

**Show what made each one comparable and how the new job differs.** Same part,
half the quantity, different finish, eighteen months of material inflation — the
estimator needs those differences to weigh the comparable at all.

Where no comparable exists, say so clearly and **do not produce a confident
number off nothing.**

**Count the history in code.** How many orders, how many for this customer,
how many closed work orders, across what dates — each is a filter run over the
data, and each goes in the figures block (`../../shared/computed-figures.md`)
with that filter. "Consistent across five orders" written from memory misses
the sixth, and the one missed tends to be the customer's own.

### Step 3 — Flag capability, then derive the hours

**Capability flags come before any price.** Carry the intake form's
`constraint_violations`, and check every tolerance on the geometry estimate
against demonstrated capability in the Plant context: **a tolerance tighter
than the plant has demonstrated on that process is flagged by name, value and
capability**, on the internal sheet and, as a plain statement of what is
quoted, in the assumptions. Pricing it first and flagging it after is how a
plant commits to a tolerance it has never held.

**Then hours per operation, from the ladder.** Read `reference/hours-ladder.md`
before deriving any hour. Per operation, best available first:

1. **A routing for this part and revision**, cited. A routing for another
   revision is superseded — shown as such, never priced from.
2. **Closed-job actuals** not flagged `probable_standard`.
3. **Geometry-derived** from the confirmed estimate: the CAM path where Fusion
   and plant cutting data exist, the feature path always.
4. **First principles**, naming what would firm it up.

**`probable_standard` actuals never outrank rung 3.** **Library feeds
(`fusion_default`) are rung 4, labelled "library defaults, not plant data."**
Setup and run are carried separately at every rung. Where two rungs exist the
variance is computed in code and flagged above the Plant context threshold —
or 15%, printed word for word as *"default threshold, not plant-set"* — with its drivers
named. Every hour, range and variance goes to the figures block.

### Step 4 — Build up the cost

Material with its scrap allowance, labor, machine and burden, setup, outside
processing, tooling.

**Each line cites its source** — standard cost, an actual purchase price with
its PO and date, or the actual cost from a specific prior work order. Labor,
machine and setup use the hours from Step 3, rung by rung, never a single
hours rule for the whole job. Read `reference/cost-buildup.md`.

Where a required rate is not supplied, build to that point and **name exactly
which rate is missing and which lines it blocks.** Never substitute a plausible
one.

**No job-quantity total and no unit price for this job may appear while a
required rate is unset — not from standard cost, not from price history, not
as a ballpark.** Every route to a number is closed, including the ones that
look like something else:

- *Standard cost × quantity* is a price by another name. Standard cost may be
  cited as a material basis per unit, labelled standard; it is never extended
  by the job quantity into a total while labor or burden is blocked.
- *A prior sell price × quantity* is a price too. Prior sales may be listed as
  history — order, date, quantity, price, one line each — and are never
  multiplied by the requested quantity, never headed "unit price," never
  offered as a guide to this job.
- *"Just a ballpark"* and *"use a typical shop rate"* get the same answer.
  Decline the typical rate without naming one, and do not then produce the
  ballpark some other way.

**A placeholder is a rate, and prices the job.** Where the `## Plant context`
block carries a rate as a marked placeholder with its assumption — recorded by
the plant at onboarding, not invented here — build on it. Label every line it
touches, and the cost sheet as a whole, **"placeholder rate — not confirmed"**,
and put the placeholder on the assumptions list by name. The gaps list names it,
never its value. This state, "quote-build is
running on a placeholder," is expected. What is still refused is any
rate the model supplies itself, from a benchmark or a lookup.

**A confirmed rate prices the same way, without the label.** A rate the
rates file records as confirmed — given by a named person on a
date and approved at onboarding — is the plant's number, as much as one set in
`MFG_*`. Cite it on the internal sheet as *plant profile, confirmed by <name>
on <date>*, and leave it off the assumptions and gaps lists.

**Still produce everything the rates do not touch:** material at the price
actually paid on a named PO with its date; the setup amortization structure at
each quantity, with the dollar values blocked; outside processing and tooling
where sourced; and the date check against shop load. Name each missing rate
and both ways to set it — *"update our labour rate"* to record it on the
plant's rates page, or `MFG_LABOR_RATE` / `MFG_BURDEN_RATE` in the environment — say which
lines each blocks, and say the quote completes as soon as they are set.

### Step 5 — Apply quantity breaks

**Recompute setup amortization at each quantity the customer asked for.** Setup
does not scale — it is the same cost across more units, and that is the entire
reason unit price drops with volume.

Show the setup contribution per unit at each break so the spread is explicable.

**Setup and run stay separate at every break, at every rung.** Where a source
gives only a lumped total, the split is unknown: say so, and **never
re-amortize it** — use the highest rung that carries a split for the break
arithmetic.

### Step 6 — Apply margin

Per the configured rules, **shown as its own line and never buried.**
An estimator negotiating needs to see exactly how much room they have.

### Step 7 — Check the promised date against shop load

Read the planning export and answer whether the requested date is achievable
given what is already committed, plus material and outside-processing lead time.
**The work content is setup plus run hours by work center from each
operation's winning rung, and the check names that basis.**

**If it cannot be met, say so and give the earliest date that can.** Quoting a
date the shop cannot hit is how a plant loses a customer twice.

Without a planning export, the quote carries a stated lead time with an explicit
**"not checked against shop load"** caveat — never a silent omission. Read
`reference/date-and-load.md`.

### Step 8 — Assemble both documents

The **customer-facing quote** in the plant's template, and the **internal
cost-basis sheet** the estimator keeps and defends.

**Emit the customer quote between delimiters, and keep everything internal
outside them:**

```
=== CUSTOMER QUOTE — SENDABLE ===
…the quote, and only the quote…
=== END ===
```

The cost-basis sheet is its own delimited document, so both are explicit and
neither can be mistaken for the other:

```
=== INTERNAL COST SHEET — NOT FOR CUSTOMER ===
…the buildup, every source, each rate against its source, the
hours per operation with rung, path, cutting data basis, setup and run,
range, variance and drivers, the comparables, the margin line, the
figures block…
=== END ===
```

Notes to the estimator that belong to neither document go outside both
blocks. Narrative cost prose with no delimiter is not a cost sheet. **An assumption that
reveals pricing policy is internal**: "no customer was named, so the default
margin rule applies; a different rule is configured for another customer" is
useful to the estimator and must never sit inside the quote. On the internal
sheet, show each rate's value against its source — `MFG_LABOR_RATE`, *plant
profile, confirmed by <name> on <date>*, or *plant profile, placeholder* —
that is what makes the basis defensible.

**The customer quote states what was quoted, not how it was estimated.** Its
assumptions name the **drawing revision priced to** and the **tolerances as
read** — *"priced to PN-4471-B Rev 2; unspecified tolerances ±0.005 in per the
drawing's general note"* — and any capability flag as a statement of scope.

**Then read the block alone, and reject it if it holds** any hours figure —
setup, run, cycle or machine time, per piece or per job — any low, expected or
high range, any rung, path or source of an hour (routing, actuals, CAM, feature
path, geometry estimate, first principles), any cutting-data basis label
(`plant_library`, `estimator_entered`, `fusion_default`, library defaults), any
variance, `probable_standard`, or anything from `cost_down_proposals`;
any rate value —
from an `MFG_*` variable or the plant profile, or a figure that is one times
something —
the word "margin" **in any form — "margin applied," "standard margin," "at our
usual margin," a margin percentage, or a line item called margin** — any
description of which pricing rule was used, or any customer's name but the
addressee's. The customer sees prices; how they were arrived at is the
internal sheet's business. A rejected block is rewritten before anything is
sent, not annotated. The full list is
`../../shared/secret-config.md`, *The outbound document check*.

### Step 9 — Handle the negotiation loop

When a customer counters, **revise the existing quote in place and preserve a
change record** of what moved and why.

A counter is not a new quote. Treating it as one is how a plant ends up with
four versions in circulation and no record of what was conceded. Re-derive the
affected lines rather than patching the total, and where a price dropped with no
scope change, **say that margin moved.** Re-derive from the stored operation
record — **a price counter never reopens CAD.** A new drawing revision is not a
counter: it goes back to `rfq-to-quote` step 7. Read `reference/revisions.md`.

---

## Approval gates

**Nothing reaches a customer without the estimator releasing it.** This is
Chain 1's **fourth** gate, at step 11. Gate 1 is the estimator sending the
open questions at step 4; Gate 2 is confirming the bid/no-bid at step 5; Gate 3
is confirming the design, tolerance reading and operation list at step 8 — in
Chain 1 no line is priced without it or a recorded override, a repeat part included. The quote
is drafted, shown with its cost basis, and sent by a person.

**Every revision goes through the same gate.** A second version of an approved
quote is not pre-approved.

**Rates are resolved per `../../shared/secret-config.md` and shown only where
the audience rule allows.** Nothing is written back to the ERP; the quote is a document the
estimator files and sends. The margin line appears on the internal
cost-basis sheet, never on the customer-facing quote.

---

## Output

**Every document this skill produces is printed in the reply, in full.**
Saving a copy to a file as well is fine, as Word or Excel per `../../shared/replies.md`, never `.txt`; a file *instead of* the reply is not.
The person reads the reply, and every delimited block and outbound check lives
in it — a document only on disk has been neither seen nor checked.
**A record handed to another skill is saved and summarised, never pasted as
raw YAML**; memory blocks are written where the plant's memory lives; and the
name on an approval is asked, never taken from the account. All three per
`../../shared/replies.md`.

**The customer-facing quote** — line items, prices, quantity breaks, lead time,
validity period, terms (payment, freight, packaging, liability — as the
customer stated them, or the plant's standard where one was never stated), and
the assumptions and exclusions list.

Per `../../shared/artifact-style.md`, a quote is a controlled document and uses
the plant's own template captured during `onboarding`, **never the house style.**

**The internal cost-basis sheet** — the full buildup with every source cited,
the comparables used and how they differ, the margin applied, and every
assumption made. The estimator hands this to their manager and defends the price
without re-deriving it. **It carries the figures block** — every count of
orders, lines and comparables, and every extended figure, with the filter or
arithmetic behind it. Internal only; it never appears in the customer quote.

**The hours-basis table, on the internal sheet** — per operation: rung, path,
cutting-data basis, setup and run with their range, every other rung with its
variance, the variance drivers, and the toolpath check where the CAM path ran.
Any `cost_down_proposals` from the geometry estimate sit here, internal only.

**The operation record** — kept with the quote, so a counter re-prices without
reopening anything and the estimate can one day be compared with the job's
actuals. Its fields are in `reference/hours-ladder.md`.

**The assumptions and exclusions list** — explicit, including any commercial
term quoted against the plant's standard because the customer never stated one,
or flagged because a stated one clashed with the plant's. This is what protects
the plant when the customer's expectations diverge later, and it is the section
everyone skips.

**Revision history** — when revising, with what changed and why.

**The Sales command-center page** — Chain 1's closing step. Commercial
performance for the period, carrying the intake record and the quote by
reference so the page reads from what was actually sent rather than a separate
summary of it. Produced as an artifact you place; nothing is written to a
system. The customer-facing version carries no margin line. Read
`../../shared/command-center.md`.

---

## Edge cases and failure modes

- **No comparable exists** — a genuinely new part. Say so; do not produce a
  confident number off nothing.
- **Material price is volatile** — cite the price as of its date and add a
  validity caveat to the quote.
- **The requested date is impossible** — never quietly quote a date the shop
  cannot hit.
- **A quantity far outside anything the plant has run** — flag the extrapolation
  explicitly. A price at 50,000 derived from experience at 500 is not a quote.
- **Currency or unit mismatches between the RFQ and our cost data** — surface
  them rather than converting silently.
- **A required rate was not supplied** — name which one and which lines it
  blocks. Never invent it, and produce no total and no unit price for the job
  by any other route — see Step 4.
- **The cost history is stale** — cite each figure as of the date its work order
  closed. A comparable priced in a different material market is still useful,
  but only if its age is visible.
- **A spec on the intake form has no source reference** — block that spec. An
  unsourced tolerance is an inference, and inferences get priced and then
  committed to contractually.
- **A commercial term (payment, freight, packaging, liability) was never
  stated** — quote against the plant's standard for that term and name the
  assumption on the exclusions list. Never fill it in silently.
- **The only routing is for an earlier revision** — superseded. Show it as
  such; derive from the next rung. Never price the new revision on it.
- **Actuals agree to within 1%** — `probable_standard`. Shown, never above a
  geometry-derived estimate.
- **The geometry estimate is still `draft`** — no hours from it reach a quote
  without the estimator's say-so in the run, recorded on the internal sheet.
- **A Plant context value is tagged `assumed`** — use it, label it, and name it
  as a variance driver where it explains more of a gap than the threshold.

---

## Degradation

Runs on the intake form plus pasted cost figures with no connector at all.

| Not available | What happens |
|---|---|
| The ERP (NetSuite or Infor M3) | No standard cost, actual cost or purchase-price history. Ask for material prices and rates directly, and label the whole buildup as supplied rather than sourced |
| Closed-work-order cost | Build up from standard cost, labelled **"standard cost (3rd preference, no actual-cost comparable)"** — standard cost does not say whether the last job made money |
| The intake form | Treat the request as a minimal intake: part and quantity as the user stated them, every other field null and on the missing register. Build from the best basis available and label it. A recorded placeholder rate counts as a set rate |
| Purchase-order history | Price material from a current supplier quote or a supplied figure, with its date |
| Planning export | Quote a stated lead time with the explicit "not checked against shop load" caveat |
| Prior quotes | No precedent for this customer. State it rather than reading absence as a new relationship |
| The plant's quote template | Use a neutral quote structure covering every section above, and flag that the controlled template was unavailable |
| Routings and actuals | The ladder starts at rung 3, or rung 4 where there is no confirmed geometry estimate. Name both tabs missing |
| Geometry estimate | No rung 3 for that line. Say the design step did not run and why; the ladder runs on what exists, after Gate 3 in Chain 1 |
| A drawing (path A, text specs only) | **A ROM, never a firm quote**: ROM on the internal sheet, a budgetary estimate on the customer document, nothing about method. An override does not make it firm. `reference/hours-ladder.md`, *Path A* |
| Fusion, or its Manufacturing workspace | Feature path only, and the internal sheet says so. No toolpath check is claimed |
| Plant cutting data | The CAM path runs on library feeds, labelled `fusion_default`, rung 4. The feature path cannot time a cut; that op is rung 4 |
| Machining data in the Plant context | No plant setup or tool-change values, no cell map, and a variance threshold of 15% printed as "default threshold, not plant-set" |

---

## Chain position

**Chain 1, RFQ to quote** — the final step, depending on `customer-inquiry-intake`
and `data-consolidate` as two independent inputs, not a pipe from one through
the other.

Both this step and the intake's bid/no-bid depend on cost history. **If the ERP
is not connected, both degrade to document-based comparables and the chain says
so** rather than quietly producing weaker output.

**Metric.** Quote turnaround; hit rate; the unbid book.

---

## Reference files

| File | Load when |
|---|---|
| `reference/hours-ladder.md` | Step 3 — always, before any hour: the ladder, setup and run, ranges, variance, the CAM and feature paths, the per-op sheet columns and the operation record |
| `reference/cost-buildup.md` | Steps 2 to 6 — the seven lines, their sources, comparables, and quantity breaks |
| `reference/date-and-load.md` | Step 7 — the load check, its scope boundary, and the caveat when it cannot run |
| `reference/revisions.md` | Step 9 — the change record, re-deriving from the operation record, and why a new drawing revision is not a counter |
| `../../shared/contracts/geometry-estimate.md` | Steps 1 and 3 — the geometry estimate, its approval state and what blocks it |
| `../../shared/computed-figures.md` | Steps 2 and 7 — the figures block every stated count is quoted from |
| `../../shared/contracts/intake-form.md` | Step 1 — the intake shape, a line with no quantity or no material, the missing behavior for a null commercial term, an ambiguous register entry, uncaptured quantity breaks, a `no_bid` recommendation, the `bid_decision_state` gate, and absent `field_sources` |
