---
name: rfq-to-quote
description: "Runs the whole RFQ-to-quote chain end to end: reads the inquiry and its drawings, checks it against what the plant can build, drafts the questions back, returns a provisional bid/no-bid, pulls cost history, routings and closed-job actuals, builds an internal estimating model in Fusion where connected (from the drawing, a prior part's model saved as new, text specs as a ROM only, or a STEP file), derives machine hours per operation with each hour's basis labelled, and drafts the quote with its cost basis shown. Four approval gates, and the chain pauses for days while the customer answers. Use when someone says \"run the RFQ chain,\" \"take this RFQ all the way to a quote,\" \"quote this end to end,\" \"quote this from the drawing,\" or names an inquiry and asks for the full workflow."
compatibility: "Requires none. Chains customer-inquiry-intake, data-consolidate and quote-build, and runs the design step itself. Reads Microsoft 365 and NetSuite or Infor M3 where connected, and Autodesk Fusion (desktop, open) for the design step and CAM hours; runs on a pasted RFQ and file exports with no connector, with every missing piece labelled. Nothing reaches a customer without the estimator releasing it. Resumable: answers arriving days later re-enter the chain rather than starting a new one."
---

# RFQ to Quote

Chain 1. `customer-inquiry-intake` → `data-consolidate` → design step →
`quote-build`.

**This chain does not run in one sitting**, and building it as though it does
is the main way it goes wrong. Steps 1 to 5 happen when the RFQ lands. Then it
pauses while the customer answers, often for days, which is usually the longest
single stretch in quote turnaround. Treat the inquiry as resumable state.

**Every member step runs through its member skill — load its SKILL.md before
the step, and produce what it produces.** Steps 1 to 5 are
`customer-inquiry-intake`; step 6 is `data-consolidate`, backflush check
included; steps 9 to 11 are `quote-build` with its
`../quote-build/reference/hours-ladder.md`, ending in its two delimited documents. A chain
that prices from memory of its members drops exactly the rules that make the
price defensible: the ladder, the default variance threshold, the outbound
check.

**Quick start**

```
→ Steps 1-5 on arrival. Then STOP and wait for the customer
→ Step 3 can short-circuit: a hard disqualifier ends the sequence before we ask anything
→ Step 5 never waits. Provisional score on what is known
→ Answers re-enter at step 2, NOT step 5. The gaps register shrinks and step 5 re-scores
→ No answer? Stale. Never cancelled, never declined
→ Step 6 BEFORE step 7: a current-revision routing makes the design a cross-check, not the basis
→ Step 7 builds an internal model per path: C2 drawing, B prior model saved as new, A text (ROM only), C1 STEP (unverified)
→ Integrity check before and after every CAD step. The prior model is never overwritten
→ Fusion missing? Hand-entered features or no design step. Labelled, never a stop at step 7
→ Step 7 can be skipped; Gate 3 never is. A repeat part stops there too, on its routing and tolerances
→ Four gates: send questions, confirm bid/no-bid, confirm the design, release the quote
```

---

## Inputs

**First, find the plant setup:** from the task's own folder (never `cd` into the plugin), run
`python3 -I <this skill's folder>/../../shared/scripts/plant_setup.py find`, do its `setup_page_first` step, then read the profile at
`profile_path` and any rate at `rates_path`, per `../../shared/replies.md`.

| Input | Source | Form |
|---|---|---|
| The RFQ and its drawings | M365 mail and attachments, a folder, or pasted | PDF, XLSX, DOCX, image, email body, STEP |
| Customer answers, when they arrive | Conversation, or a forwarded reply | Text |
| Routings and closed-job operation actuals | Through `data-consolidate` | Dataset v4 |
| Machining data | `### Machining data` in the `## Plant context` block | Config |
| Fusion, for the design step | The desktop app, with the connector | Live CAD connection |
| Everything else | Whatever the three member skills read | See each skill |

---

## The twelve steps

**1. The RFQ arrives**, in whatever format the customer sent it. Hand it to
`customer-inquiry-intake`. A multi-attachment package is one inquiry.

**2. Extract into the intake form**, with missing and ambiguous flagged
separately, every tolerance carrying how it was read, and **each line's
`geometry_path` classified** — `C2` drawing, `C1` STEP, `B` prior part, `A`
text only, `none`. This is also where a customer's later answer re-enters.

**3. Check against the plant's constraints.** A **hard disqualifier stops the
sequence here** with a no-bid recommendation and its specific reason, before
the plant engages the customer at all. There is no point asking five questions
about a part the plant cannot make.

Two limits, both load-bearing. It stops the *sequence*, not the inquiry: the
estimator can override and proceed, and the inquiry stays open. And only
violations determinable from **stated facts** qualify. Anything resting on a
missing field is a scoring input for step 5, not a stop.

**4. Draft the open questions** back to the customer, as sendable email text —
including a drawing with no revision and any change the customer says is
pending. **Gate 1** — the estimator sends them. Nothing goes to a customer
from here. When they say they have, record `questions_sent_at` and `_by`, and Gate 1
in `gates_passed`: the stale clock starts there.

**5. Return the provisional bid/no-bid**, with its reasoning and the specific
unanswered questions that would change it, **per line as well as overall**: an
RFQ whose lines deserve different answers is `partial`, with each line's
`line_recommendation`. **Gate 2** — the estimator confirms or declines, per line
where the lines differ, and `bid_decision_basis` records what they ruled on.
Record a yes as Gate 2 in `gates_passed`.

**Step 5 never waits.** Most RFQs arrive with at least one gap, so a
recommendation that blocked on answers would stall the chain on nearly all of
them. It sits after the questions rather than at the front because a sound call
often needs those questions already in flight, but it is still ahead of every
costing step.

**Then the chain stops.** While any drafted question is unanswered, the first
pass ends here, and says so in these terms: *"Paused after step 5, at Gate 1 and
Gate 2 — the questions are drafted for you to send, and the bid/no-bid is
provisional until you confirm it. Steps 6 to 11 run when the customer answers,
or when you tell me to quote with those questions as exclusions."* **No
customer-facing quote — no price, no lead time, no terms — is drafted in the
same pass as the questions it depends on**, even when the request was "take
this all the way to a quote." A quote built on an open question prices a guess,
and once it exists it gets sent. The estimator may still choose to quote on
exclusions; that is their call at Gate 2, made after seeing the questions, not
a default.

**A pause is saved, so a new session can resume it.** Save the intake form on
the Open work page as the contract names it, with `open_questions` word for
word as sent, set `paused_at_step` and `waiting_on`, and write the inquiry's line to the page's `## Open inquiries`
block, per `../../shared/contracts/intake-form.md` and
`../../shared/replies.md`. Name the page and the file on it. On resume, bring
in the page, read the line, open the form from it, and continue at
`paused_at_step`; never start the inquiry over.

**6. Pull cost history, comparables, routings and operation actuals** via
`data-consolidate` and the ERP, with the backflush check — load
`../data-consolidate/SKILL.md`; actuals agreeing within 1% are
`probable_standard`, all of them, not the one that happens to equal the
routing. **This runs before
the design step on purpose:** where a current-revision routing or trustworthy
actuals exist, the model is a cross-check, not the basis.

**7. The design step.** Per line, by path, build the internal estimating model
in a new Fusion document, every feature citing its source, with the
document-integrity check before and after: **C2** from the drawing; **B** by
opening a different prior part's model, applying the drawing's changes and
saving as a new document, the prior model never overwritten, falling back to
C2 when it is unavailable; **A** from text specs, every dimension `from_text`,
**a ROM only, never a firm quote**; **C1** by importing the STEP and reading
it, nothing generated, **the import unverified**. Emit the
**geometry estimate**, `approval.status: draft`, per
`../../shared/contracts/geometry-estimate.md`. **Skipped for a line with a
current-revision routing** unless the estimator asks for a cross-check. Skipping
step 7 never skips step 8. Read
`reference/design-step.md` before the first CAD call.

**8. Gate 3 — the estimator confirms the design.** The model, the tolerance
reading, the datum assumptions (every `inferred` datum, by name), the operation
list, and the open questions the model raised. **Every line stops here,
a repeat part included.** A line with no model (a repeat part, a current
routing, no Fusion) is shown the operation list it would be priced from and the
tolerance reading (for a part named by number only, the revision its routing is for, and
that no drawing was read): *"Paused at Gate 3, step 8. Line 1 is a repeat part, so no
model was built. Confirm or correct its operation list and tolerance reading
below; I price it after your yes."* A Gate 2 yes or "same as last time" is not a Gate 3 yes, and the
turn that shows the list does not also price it. **No hour or price is computed
for a line until this yes, or an override the estimator gives and the record
keeps.** Record the yes, with its lines and revision, in the intake form's
`gates_passed`.

**9. The hours step**, through `quote-build` — load `../quote-build/SKILL.md`
and `../quote-build/reference/hours-ladder.md` first: the CAM path where Fusion
Manufacturing and plant cutting data exist, the feature path always — setup
hours and run minutes per operation, low, expected and high, each labelled with
its basis, each toolpath verified by geometry.

**10. The ladder per operation**, through `quote-build`: routing, then
recorded actuals, then geometry-derived, then first principles; variance where
two exist; setup and run apart; capability flags; the load check by work center.

**11. The customer quote and the internal sheet**, as `quote-build` emits them:
`=== CUSTOMER QUOTE — SENDABLE ===` and `=== INTERNAL COST SHEET — NOT FOR
CUSTOMER ===`, each closed with `=== END ===`, the outbound check run on the
first. **Gate 4** — the estimator reviews and releases.

**12. When something comes back.** See *Resuming*, below.

---

## Approval gates

**Four, and the count matters** — a reader who thinks there are three has lost
the one that stops an unconfirmed model pricing a job, and a reader who thinks
there are two has lost the one that stops mail reaching a customer.

| Gate | Where | What it protects |
|---|---|---|
| 1 | Step 4 | The estimator sends the questions. No mail leaves on anyone's behalf |
| 2 | Step 5 | The estimator confirms bid/no-bid. This is what makes the chain valuable rather than merely fast |
| 3 | Step 8 | The estimator confirms the model, the tolerance reading, the datum assumptions and the operation list; for a repeat part, the operation list and tolerance reading. Hours are derived from what was confirmed, not from what was generated |
| 4 | Step 11 | The estimator releases the quote |

Nothing reaches a customer without human release. The generated model never
reaches a customer at all.

**Asked where sign-off is needed, answer with this table** — each gate, its
step, and what the estimator does there. "All four gates are still with the
estimator" is true and tells them nothing. And whenever the chain stops, it
names the gate and the step it stopped at. What a yes at a gate does and does
not cover — including that a Gate 3 yes does not carry to a later drawing
revision — is `../../shared/approval-gates.md`.

---

## Resuming

### When the answers come back

**An answer is new source material.** It re-enters at **step 2**, not step 5 —
it is extracted like anything else with its own source reference, the gaps
register shrinks, and step 5 re-scores on the fuller picture.

It **revises the existing inquiry**. It never opens a new one. When the
inquiry came from the Open work page, **the reply's first line says so**:
*"Picking up EH-RFQ-0912 from your Open work page, paused at step 5."* Match
each answer to its question by the numbers in the saved `open_questions`.

**Where an answer flips the recommendation, say so and say why.** A
recommendation that silently reverses between two readings is worse than either
version of it. **And an earlier Gate 2 yes lapses**: it covered the
recommendation as shown in `bid_decision_basis`, not the new one. Return the
decision (and the changed line's) to `draft`, set `bid_decision_reset` to what
changed, and ask Gate 2 again naming the change. Never quote a line on a yes
given before it flipped.

### When a revised drawing arrives

**A new drawing revision re-runs step 7** for the lines it touches: a new
model, a new geometry estimate, a new Gate 3. The previous Gate 3 yes covered
the previous revision and nothing else. Hours and price follow from the new
confirmation.

### When the customer counters on price

**A price counter does not re-run step 7 and never reopens CAD.** Nothing about
the part changed. `quote-build` re-derives from the stored operation record,
and the revision goes through Gate 4 like any other.

### When they never come back

After the interval (`MFG_RFQ_STALE_DAYS`, the profile, or 5 business days by
default, per `customer-inquiry-intake`) the inquiry surfaces as **stale**, carrying its
provisional recommendation and its still-open questions, so the estimator
quotes it with exclusions or drops it deliberately.

**A declined inquiry is never surfaced as stale**: it has been decided.

**Stale is a visibility change, never a status change.** Nothing here cancels,
declines, closes or no-bids an inquiry because a customer went quiet. Letting
it go quiet is how an RFQ joins the unbid book, which is one of this chain's
own metrics.

---

## Output

**Every document this skill produces is printed in the reply, in full.**
Saving a copy to a file as well is fine, as Word or Excel per `../../shared/replies.md`, never `.txt`; a file *instead of* the reply is not.
The person reads the reply, and every delimited block and outbound check lives
in it — a document only on disk has been neither seen nor checked.
**A record handed to another skill is saved and summarised, never pasted as
raw YAML**; memory blocks are written where the plant's memory lives; and the
name on an approval is asked, never taken from the account. All three per
`../../shared/replies.md`.

Everything the member skills produce, in order: the intake form, the open
questions as sendable text, the provisional recommendation with what would
change it, the **geometry estimate** per line (or the reason there is none),
the customer-facing quote, the internal cost-basis sheet with its **hours-basis
table** — rung, path, cutting-data basis, setup and run, range, variance and
drivers per operation — and the assumptions and exclusions list.

**The Sales command-center page** — commercial performance for the period,
carrying the intake record and the quote by reference. An artifact you place;
nothing is written to a system. Read `../../shared/command-center.md`.

---

## Edge cases and failure modes

- **A hard disqualifier fires at step 3** — the chain stops before step 4. The
  inquiry stays open and the estimator may override.
- **The estimator declines at Gate 2** — `quote-build` blocks. Reopening is a
  new decision, not a quote.
- **The estimator declines the model at Gate 3** — no geometry-derived hours.
  Correct the model and re-confirm, or confirm the operation list from the
  rungs that remain, then price.
- **A repeat part with a current routing** — no model, and Gate 3 still runs.
  The routing or the drawing may have changed since the last job.
- **A revised RFQ arrives mid-chain** — it supersedes, and the chain resumes
  against the revision rather than running twice.
- **The customer answers only some questions** — re-score on what arrived, and
  keep the rest open. Partial is normal.
- **The only routing is for an earlier revision** — superseded. Step 7 runs as
  though there were no routing, and the old routing is shown, never priced.
- **Foreign geometry appears in the Fusion document** — the step fails. Ask
  the user to restart Fusion. Never build on top of it.
- **Asked to update the prior part's model in place (path B)** — decline in
  one line. The adapted model is always a new document.
- **Asked to send a path A line as a firm quote** — decline. A firm quote
  needs a drawing, and the drawing re-runs step 7.
- **The model suggests a cheaper way to make the part** — it goes in
  `cost_down_proposals`, on the internal sheet. Never to the customer.

---

## Degradation

| Not available | What happens |
|---|---|
| The ERP (NetSuite or Infor M3) | **Steps 5 and 6 both degrade** to document-based comparables, and the chain says so rather than quietly producing weaker output |
| The capability profile | Step 3 cannot run its constraint check. Say so; do not report a clean check that never happened |
| M365 | Accept the RFQ pasted or uploaded. The chain is otherwise unchanged |
| Fusion | **The chain still completes.** Step 7 offers a hand-entered feature list — prefilled from the drawing as read, every row cited, `origin: hand_entered` — for the estimator to confirm at Gate 3. Without it, step 7 is skipped and, after Gate 3, the ladder starts at whatever rung exists, down to first principles, labelled. Say "Fusion not connected — no model built" on the internal sheet |
| Fusion Manufacturing (CAM) | Feature path only, and the label says so |
| Plant cutting data | The CAM path runs on library feeds, labelled `fusion_default`, rung 4 |
| Routings and actuals | Tabs named missing. The ladder starts at rung 3 |
| A prior part model (path B) | **Falls back to C2**, built from the drawing in a new document, and says so with the reason. The prior model is never written to |
| CAD, on a STEP file with no drawing (path C1) | **"C1: STEP read without CAD (unverified)"** — the STEP read as a text file, every value cited and labelled unverified. Else a hand-entered feature list, else skip step 7, labelled |
| A drawing (path A, text specs only) | Built from the text, every dimension `from_text`. **A ROM, never a firm quote** — budgetary on the customer document, and nothing about how it was estimated |
| Foreign geometry in the document | Step 7 fails for that line. The user restarts Fusion |

---

## Chain position

**This is Chain 1 itself.** Members: `customer-inquiry-intake`,
`data-consolidate`, `quote-build`, with the design step run here.

**Metric.** Quote turnaround, owned jointly by `customer-inquiry-intake` and
`quote-build`. Hit rate and the unbid book, owned by `quote-build`.

---

## Reference files

| File | Load when |
|---|---|
| `../customer-inquiry-intake/SKILL.md` | Steps 1 to 5 and 2-on-return |
| `../data-consolidate/SKILL.md` | Step 6 — routings, actuals and the backflush check |
| `reference/design-step.md` | Steps 7 and 8 — the paths, the build, the integrity check and Gate 3 |
| `../design-space-explore/reference/cad-adapter.md` | Step 7, before the first Fusion call — the create-from-scratch, save-as-new and STEP import calls, and the connector behaviors that break them |
| `../design-space-explore/reference/adapt-prior-model.md` | Step 7, path B — open the prior model, apply, save as new, never overwrite |
| `../quote-build/SKILL.md` | Steps 9 to 11 |
| `../../shared/contracts/intake-form.md` | The handoff, including `geometry_path`, `bid_decision_state` and `inquiry_state` |
| `../../shared/contracts/geometry-estimate.md` | Step 7's output and what Gate 3 moves |
| `../../shared/command-center.md` | The Sales page, and why it is never a write |
| `../../shared/approval-gates.md` | At every gate — what a yes covers, and how to say where the chain stopped |
