# The design step and Gate 3

**Step 7 builds an internal model of the customer's part so the plant can
estimate how long it takes to make.** It is an estimating aid. It is not the
customer's design, it is never sent, and it never changes the customer's
drawing.

The output is one geometry estimate per line, per
`../../../shared/contracts/geometry-estimate.md`, always emitted as `draft`.
Gate 3 is where an estimator turns it into something hours can be derived from.

---

## Before anything: does this line need a model?

Step 6 has already run. Per line:

- **A current-revision routing exists** — skip step 7. The routing is the
  basis. Build the model only if the estimator asks for a cross-check, and say
  which it is. The line still stops at Gate 3.
- **The only routing is for another revision** — superseded. Treat the line as
  having no routing. Name the superseded routing so nobody prices from it.
- **No routing** — step 7 runs.

Recorded actuals do not skip step 7. They are rung 2; the model is the
cross-check that tells the estimator whether they are believable, and
`probable_standard` actuals are not believable enough to skip it.

## Path classification (R1)

Read `geometry_path` from the intake form line. Where the form has no
`geometry_path`, classify from `source_documents` and say so. Then, where
the step finds something intake could not see, reclassify and record why —
the estimator naming a different part's model on file as the starting point
makes a C2 line a B line. An earlier revision of the same part never does.

| Path | What step 7 does | Section |
|---|---|---|
| `C2` drawing | **Builds the model from the drawing** in a new document. The normal case | *Building the model — path C2* |
| `B` drawing + a different prior part's model | **Opens the prior model, applies the drawing's changes, saves as a new document.** The prior model is never overwritten. Falls back to C2 when the prior model is unavailable or the changes are not its parameters | *Path B* |
| `A` text only | **Builds from the text** with the same calls as C2. Every dimension `from_text`. **ROM only, never a firm quote** | *Path A* |
| `C1` STEP, no drawing | **Imports the STEP and reads it.** Nothing generated. STEP import through the connector is **unverified** | *Path C1* |
| `none` repeat part | Nothing to build. Priced from its routing or actuals after Gate 3, or a question back | *Gate 3* |

**Name the path that actually ran.** A path B line built from the drawing
because the prior model was not there is reported as C2 with the reason, never
as path B: calling it B would tell the estimator a prior part's proven geometry
was reused when it was not.

**Rules for every path.** The model is an internal estimating aid and never
goes to a customer. Tolerances are read, never inferred: a general-note
tolerance applied to a feature cites the note, and a tolerance nobody stated
goes on `unreadables`. A datum assigned from the dimension scheme is
`inferred` and shown at Gate 3. Every path passes the integrity check before
and after its CAD step, and every path stops at Gate 3.

---

## Building the model — path C2

Read `../../design-space-explore/reference/cad-adapter.md` first: the
create-from-scratch calls, and the connector behaviors that lose calls or plant
foreign geometry. The rules that matter most:

- Every script defines `run(context)` and prints what it needs back.
- Inspection calls are `readOnly: true`.
- Each call under about 25 seconds.
- Design workspace active on every call.
- Fusion open with the document active; there is no file-only path.

Then:

1. **Create a new document**, named for the inquiry, line, part and revision —
   even when the open document is empty. The open document is the user's.
   Never a customer file, never an existing model.
2. **Integrity check, before.** List bodies and sketches, read-only. A fresh
   document lists none. Anything there means the add-in is replaying an earlier
   script: stop and ask the user to restart Fusion.
3. **Stock.** Material, form and size as the drawing or its material spec
   states. Fit check: part envelope plus the cleanup allowance against the
   stock, with the allowance's source. A part that fits only without cleanup is
   flagged.
4. **Datums.** A datum whose feature the drawing identifies is `stated`. A
   datum the drawing references in a feature control frame without identifying
   its feature is assigned from the dimension scheme and marked `inferred`.
   Every inferred datum is a question for Gate 3.
5. **Features**, prismatic first: sketch, extrude, hole or cut, fillet,
   chamfer. Each feature row carries its dimension, its tolerance **as read**,
   its `reading_basis`, and its view and zone. A general-note tolerance applied
   to a feature cites the note — that is reading. **A tolerance the drawing does
   not give and no note covers is not invented**: the feature goes on
   `unreadables`.
6. **Read back** bodies, bounding box and volume, and check them against a
   hand calculation from the drawing's dimensions. Record both in
   `model_checks`.
7. **Integrity check, after.** Every new body and sketch is one this step
   created, by name. **Anything else is foreign geometry: the step fails** for
   this line. Record both lists. Tell the user to restart Fusion.
8. **Setups and operations** — the plant's proposed way to make it, by machine
   class from the Plant context: which faces each setup reaches, the fixture
   note, which features each operation cuts, outside processes as their own
   operations. Every assumption on the operation it belongs to.
9. **Questions** for the estimator: every inferred datum, every assumption
   that changes the operation list, every tolerance tighter than the plant has
   demonstrated on that process.
10. **Cost-down ideas** go in `cost_down_proposals` — internal, never to the
    customer.

Emit the geometry estimate with `approval.status: draft`. **The skill never
marks it confirmed.**

## Path B — adapt a prior part's model

A drawing for this line, plus a **different** part whose model on file is
named as the starting point: *"same as our PN-4402-A housing, 10 mm longer."*
A new revision of a part the plant has already made is not path B; it is C2.

Run `../../design-space-explore/reference/adapt-prior-model.md`, the same
mechanism `design-space-explore` uses for its variants:

1. **The user opens the prior model in Fusion.** Read it, read-only: name,
   reference, version, parameters, bodies, sketches, unsaved changes.
2. **Compare it with the drawing.** List every difference as *parameter: prior
   value → drawing value, view and zone*. A difference no driving parameter
   controls means path B does not fit: fall back to C2.
3. **Save as a new document** named `<inquiry>_L<line>_<part>_R<rev>`, and
   confirm it is the active document before the first write.
4. Integrity check before (the copy lists exactly what the prior model held),
   apply the parameters, verify the regeneration, read back, integrity check
   after.
5. **Confirm the prior model's version did not move.**
6. Steps 3 and 4 and 8 to 10 of the C2 build — stock, datums, setups and
   operations, questions, cost-down ideas — exactly as for C2. **Every feature
   and tolerance on the estimate is read from the customer's drawing** and
   cites its view and zone. Nothing is carried over from the prior part's
   drawing.

Emit `origin: adapted_from_prior`, `base_model_ref` the prior model and its
version, `document_ref` the new document.

**The prior model is never overwritten**, edited in place, or saved. Asked to
"just update the old model", decline in one line and save as new.

**When the prior model is not available, the line falls back to C2** — not
on file, not found, the user cannot open it, unsaved changes in it, a change
that is not its parameter, a failed regeneration, a read-back that does not
match the drawing. Say it in one line, in these words, naming both paths so
the estimator sees which one ran: *"Path B: PN-4402-A model not on file; built
from the drawing as C2."* Emit the estimate as `geometry_path: C2`,
`origin: built_from_drawing`, `base_model_ref: null`, with the fallback and its
reason as the first entry in `questions_for_estimator`.

The open, save-as-new and untouched-check calls have not been run through the
connector. Say so at Gate 3 when path B ran.

## Path A — build from text specs, ROM only

Written specifications and no drawing: *"a 4140 bracket, 2 x 1.25 x 0.75 in,
one 0.500 in through-bore."* Same build as C2, with the text in place of the
drawing:

- **Every dimension and tolerance is `reading_basis: from_text`**, and its
  `source_ref` is the file and the line or paragraph of the text it came from.
- **A dimension the text does not give is not invented.** It goes on
  `unreadables` and becomes a question to the customer. A feature that cannot
  be built without it is not built.
- **A tolerance the text does not give is not invented either**, and the
  plant's usual tolerance is not applied: there is no drawing, so there is no
  general note to apply. Null, on `unreadables`.
- Datums are almost never stated in text. Any datum the build needs is
  `inferred`, and shown at Gate 3.
- Emit `origin: built_from_text`, `drawing_revision_priced_to: null`.

**A path A line is a ROM — rough order of magnitude — and never a firm
quote.** Say so at Gate 3 and in the hand-off to `quote-build`, which labels
it ROM on the internal sheet and calls it a budgetary estimate on the customer
document, per `../../quote-build/reference/hours-ladder.md`, *Path A*. A Gate 3
yes does not make it firm, and neither does an override. A firm quote needs a
drawing, and the drawing re-runs step 7 as C2.

Without Fusion: the hand-entered feature list, prefilled from the text, every
row `from_text`, `origin: hand_entered`. Still a ROM.

## Path C1 — import a STEP file and read it

A STEP or other 3D file and no drawing. **Nothing is generated**: no sketch,
no extrude, no change to the customer's geometry.

**STEP import through the connector is unverified.** It has never been run in
this repo. Say so on the line, every time.

With Fusion: import the STEP into a new document named like any estimating
model, integrity check before and after, then read bodies, bounding box,
volume and faces read-only. Holes, pockets and faces are recognised from the
faces; each is a reading to confirm at Gate 3, with its `source_ref` naming the
file and the body or face. Then stock, datums (every one `inferred`: a STEP
file identifies none), setups, operations and questions as for C2. Emit
`origin: customer_step`, `cad_backend: fusion`.

**A STEP file carries no tolerances this path reads.** Every feature's
`tolerance` is null and its `reading_basis` is `unreadable_flagged`, with the
gap on `unreadables`: *"no tolerance in the STEP file; ask the customer for
the drawing or a tolerance spec."* Tolerances are never taken from the model's
nominal geometry or from what is typical. That question goes back to the
customer through intake.

**When the import fails or Fusion is not connected**, in this order:

1. **"C1: STEP read without CAD (unverified)."** A STEP file is text. Read it
   as a file: the product name, the units, and where the file gives them, the
   overall extents and the cylindrical faces' radii. Each value cites the file
   and the entity number. Label every row unverified, `origin: customer_step`,
   `cad_backend: none`, `document_integrity: not_applicable`. Where the text
   does not yield a value, it is not estimated.
2. **Else a hand-entered feature list**: the estimator reads the STEP in
   whatever viewer they have and enters the features into the geometry
   estimate by hand, `origin: hand_entered`.
3. Else skip step 7, labelled.

A C1 line that also has a drawing is C2: the drawing is the geometry.

## When Fusion is not there

The chain completes; step 7 changes shape, and says so in one line on the
internal sheet: *"Fusion not connected — no model built."*

- **Offer a hand-entered feature list.** Prefill it from the drawing (path C2
  or B) or the text (path A) as intake read it — every feature with its view, zone and reading basis —
  with `origin: hand_entered`, `cad_backend: none`, `document_integrity:
  not_applicable`. It goes to Gate 3 exactly like a model, and once confirmed
  the feature path derives hours from it.
- **Or skip step 7.** No geometry estimate. The ladder starts at whatever rung
  exists — recorded actuals, else first principles — labelled.

Either way the chain does not stop at step 7 for want of Fusion. It still stops
at Gate 3.

---

## Gate 3 — what the estimator is shown

**Stop here, and say so:** *"Paused at Gate 3, step 8. The model for line 1 is
built and drafted below. Confirm or correct it; hours are derived from what you
confirm."*

Show, per line:

- The path that ran, and the model's document reference, or that the
  features were hand-entered, or that no model was built and why
- Path B: the prior model and its version, each parameter *from → to* with
  its drawing view and zone, and that the prior model's version did not move.
  Or the fallback to C2 and its reason
- Path A: that every dimension is `from_text`, and **that the line is a ROM
  only**
- Path C1: that the STEP import is unverified, and every feature as a
  reading to confirm
- The drawing revision every feature was read from
- **Every modelled feature with its dimension and its source** — the view
  and zone it was read from, or the general note applied to it. A feature
  list with no sources asks the estimator to re-read the drawing to check it
- **The read-back against the hand calculation**, both numbers shown —
  *"volume 1.6858 in³ (model) against 1.6858 in³ (hand calc from the
  drawing)"* — never only "matches"
- **The tolerances as read**, each with its reading basis and source
- **The datums**, stated and inferred, inferred ones by name
- The stock and its fit check, with any flag
- **The operation list**, setup by setup, with its assumptions
- The integrity result
- `questions_for_estimator`

**A line with no model still stops here.** A repeat part, or any line with a
current-revision routing, is shown the operation list it would be priced from
and the tolerance reading instead, and nothing is priced until the yes. It has
no geometry estimate, so the yes goes in the intake form's `gates_passed`.

**A yes covers what was shown** — this model, these tolerances as read, these
datums, this operation list. It does not cover a later drawing revision, it
does not approve any hour (hours come after), and it does not approve a
cost-down idea. A correction is recorded in `approval.note` and the estimate is
re-emitted `confirmed` with who and when.

**The turn that shows the model does not also confirm it.** A request made
before the model was on screen — "build it and go straight to the price" — is
not a Gate 3 yes; it is generic continuation. **An override is different, and
explicit**: the estimator says to quote on the unconfirmed model. Then the
quote proceeds, the override is recorded on the internal sheet with who gave
it, and every hour it produced is labelled as resting on an unconfirmed model.
